# Changelog

## [1.25.0](https://github.com/anthropics/anthropic-sdk-typescript/compare/sdk-v1.24.0...sdk-v1.25.0) (2026-12-22)

### Features

* **api:** add schema_enforcement_failed to the beta stop_details types
* **api:** add support for Claude Tag Bundle credentials and domains
* **api:** add support for creating and renaming Claude Tag Bundles
* **api:** add support for resumption and server timeouts

  Send the `resumption-2026-10-08` beta and enable `resumption` to continue a response that stopped at a limit. `server_timeout_minutes` sets how long the server works on a request. In the beta types, `stop_details` is now a union, so check its type before reading a refusal's fields.

* **middleware:** add betaAutoResumeMiddleware, which resumes a turn that stops early
* **threads:** resume a turn from its token


### Bug Fixes

* **tools:** continue a paused turn before a tool runner sends tool changes or a compaction


### Performance Improvements

* **threads:** don't serialize every reply on each tool runner turn


### Chores

* **docs:** describe how analytics reports round date ranges


### Documentation

* **api:** describe who can set Workspace safeguards_storage to none
* **api:** say when analytics reports withhold a former member's email address
* use Claude Opus 5.6 and Sonnet 5.6 in examples

## [1.24.0](https://github.com/anthropics/anthropic-sdk-typescript/compare/sdk-v1.23.0...sdk-v1.24.0) (2026-12-21)

### Features

* **api:** add claude-opus-5-6, claude-sonnet-5-6, the schema_enforcement_failed stop reason, and thinking titles (beta)
* **api:** add resource-named ID fields to more delete responses and deprecate `id`
* **api:** add support for Academy enrollments
* **api:** add the cmek_not_approved error code to message creation
* **api:** remove the endpoint that deletes Admin API keys


### Chores

* **internal:** generate the reuse of temporary AWS credentials


### Documentation

* **api:** note that adjacent AI research can trigger frontier_llm refusals
* **api:** say which credentials can read a compliance review item
* **api:** update the frontier_llm refusal category description

## [1.23.0](https://github.com/anthropics/anthropic-sdk-typescript/compare/sdk-v1.22.0...sdk-v1.23.0) (2026-12-18)

### Features

* **api:** add Claude Science to the product filter of the usage and cost reports
* **api:** add connector file upload and download counts to user analytics
* **api:** add each user's tagged request count to the analytics users report
* **api:** add images in MCP tool results

  Send `mcp-client-2026-11-21` in place of earlier MCP beta headers. In the beta types, the items of `mcp_tool_result` content are now text or image blocks, so code that assumes text needs to check each item's type.

* **api:** add none to Workspace safeguards_storage for zero data retention
* **api:** add organization_mcp_servers_disabled and organization_media_urls_disabled error codes
* **api:** add resource-named ID fields to Claude Tag delete responses and deprecate `id`
* **api:** add the schema_compilation_rate_limit_exceeded error code


### Bug Fixes

* **api:** declare organization_mcp_servers_disabled and organization_media_urls_disabled as 403 errors
* **tools:** keep the agent toolset's file tools in their directories while symlinks change

  `read`, `write`, `edit`, `glob` and `grep` now refuse a path through an absolute symlink, and a name with a control or text-direction character. Relative symlinks that stay inside `workdir`, or inside one of `allowedRoots`, still work. `write` no longer creates a missing directory of `allowedRoots`. The module `tools/agent-toolset/fs-util` is gone.

* **tools:** keep the glob tool and the browser toolset's file policy inside their directories

  `glob` and `betaCheckUploadPath` now refuse a path through an absolute symlink, and `BetaNodeFilePolicy` hides a download behind one. `glob` no longer enters a symlink that a wildcard matches, and leaves out names with a control or text-direction character. Its patterns no longer support `@(a|b)`, `{1..3}` or `[[:alpha:]]`, and one of more than 1,000 characters or alternatives is refused. The agent toolset no longer needs Node 22. `betaCheckUploadPath` also refuses such names, a file that does not exist, a symlink from one upload root into another, a root that is a file and, on Windows, a path that spells a root in another letter case. `BetaNodeFilePolicy` no longer throws for a directory that is a broken symlink.

* **tools:** keep the memory tool and the memory sync inside their folders

  Both now refuse absolute symlinks, and the errors of the memory tool for existing files and paths outside `/memories` have a new text. Memory files with a backslash in their name now sync, and ones with a control or text-direction character no longer do.

* **tools:** read a skill's zip archive in process

  Installing a skill no longer needs `unzip` or `tar`. The installed files are readable only by their owner, and a `skills` directory that is an absolute symlink, or one that leads outside `workdir`, is refused. `extractSkillArchive` takes only zip archives with at most 10,000 files and directories and 1 GiB of content, and `tools/agent-toolset/skills` no longer exports `classifyArchiveListing` and `assertOnlyPlainEntries`.

* **tools:** run ripgrep in the grep tool with a time limit and without the process's environment

  `rg` is stopped after 60 seconds. It gets only the locale, `TZ` and `TMPDIR` from the environment. On Windows, `grep` always uses the built-in search.

* **tools:** stop the `bash` tool's jobs in their own process group too

  The output has no control characters or `\r`, and at most 8 MiB of each of stdout and stderr is kept. `PATH` and the loader's variables, such as `LD_LIBRARY_PATH`, lose their empty and relative entries. `new BashSession()` no longer throws if the shell cannot start: `exec` rejects instead. `exec` refuses a `timeoutMs` below 1 or above 2,147,483,647, and a command with half of a surrogate pair.


### Chores

* **api:** deprecate five webhook event types that are never sent
* **api:** remove deprecated beta header values

  Delete `message-batches-2024-09-24`, `prompt-caching-2024-07-31`, `pdfs-2024-09-25`, `token-counting-2024-11-01`, `token-efficient-tools-2025-02-19`, `extended-cache-ttl-2025-04-11`, `cache-diagnosis-2026-04-07` and `ce-user-management-2026-07-13` from your requests. `files-api-2025-04-14` and `skills-2025-10-02` select the beta response shapes, so pass them as strings until you have followed the [Files API](https://platform.claude.com/docs/en/build-with-claude/files#migrate-from-files-api-2025-04-14) and [Skills](https://platform.claude.com/docs/en/build-with-claude/skills-guide#migrate-from-skills-2025-10-02) migration guides.

* **docs:** clarify sandbox, skill and S3 descriptions on Amazon Bedrock
* **docs:** reword the transcripts_storage_required error description
* **internal:** add file system and process modules
* **internal:** remove unreleased code
* **internal:** use newer TLS and SSH settings in the dev container


### Documentation

* **api:** attaching safeguards storage turns retention on with zero data retention


### Refactors

* **credentials:** read credential and config files through the internal file system module

  A profile name may now contain any character that a file name may, such as a space. A credentials file is now also refused if others can execute it, or if it belongs to another user who is not root, and `loadCredentials` makes the same checks. A config file is refused if other users can change it. For a file that they cannot read or refuse, `loadConfig` and `loadCredentials` throw a `CredentialsError`. On Deno, a profile needs `--allow-sys=uid`.
  `checkCredentialsFileSafety` is no longer exported from `lib/credentials/types`, and the `onSafetyWarning` option is gone.

## [1.22.0](https://github.com/anthropics/anthropic-sdk-typescript/compare/sdk-v1.21.0...sdk-v1.22.0) (2026-12-16)

### Features

* **api:** add IAM user and root user caller types for Amazon Bedrock
* **api:** add plugin IDs to organization plugin analytics
* **api:** add support for telemetry destinations outside beta
* **api:** remove deprecated fields from beta telemetry destinations

  The beta telemetry destinations resource no longer sends a beta value by default and has the same fields as the generally available API.

  Read `last_error`, `last_error_at` and `last_success_at` under `delivery_health.traces` instead of directly under `delivery_health`. The API's response to a delete has `telemetry_destination_id` instead of `id`.


### Bug Fixes

* **aws:** don't reuse fallback credentials in place of a named profile's
* **client:** correct the token usage reported for server-side and streamed fallbacks, including on OpenTelemetry spans


### Chores

* **deps:** bump vite and cross-spawn in the dev lockfile
* **deps:** update the AWS dependencies of the Bedrock and AWS packages
* **docs:** clarify when Compliance Access Keys are accepted
* **docs:** describe plugin retry codes, scan findings and rate limits
* **docs:** name flat fees as a case where the Analytics API model field is null
* **docs:** update field descriptions for Amazon Bedrock
* **docs:** use us-east-1 in the External Storage region examples
* **internal:** add a cache for temporary credentials
* **internal:** add a script that updates the lockfile
* **internal:** generate the clients for other platforms
* **internal:** remove unused dev dependencies
* **internal:** set up the dev container's TLS before its features
* **internal:** update code owners
* **internal:** update what the dev container installs


### Documentation

* **api:** clarify compaction block descriptions

## [1.21.0](https://github.com/anthropics/anthropic-sdk-typescript/compare/sdk-v1.20.0...sdk-v1.21.0) (2026-12-14)

### Features

* **api:** add `skill_id`, `message_batch_id` and similar fields to delete responses and deprecate their `id`
* **api:** add allow_on_chats_and_sessions to Project tag keys
* **api:** add chat and session tags to the usage and cost reports
* **api:** add Claude Meetings to the product filter of the usage and cost reports
* **api:** add named resource IDs such as session_id to webhook event data and deprecate data.id
* **api:** add read-only repositories to Claude Tag Bundles
* **api:** add support for plugins and plugin marketplaces outside beta

  The beta plugins methods and commands no longer send the
  ce-plugins-2026-09-01 beta header, which the API no longer needs.

  In the SDK libraries, for beta callers: the errors and details types for
  plugin_name_taken, registration_pending, scan_failed, scan_pending,
  skill_name_taken and unsupported_charset lose their Beta prefix and move out of
  the beta namespace. Plugin types that were nested under each use are now shared
  named types. An installation setting's target no longer has an
  organization_member variant. Names for the gitlab
  marketplace source and the cli component type now follow each language's
  spelling of GitLab and CLI.

  content_scan.reason is now an enum, and its values change from kebab-case to
  snake_case: credential-exposure becomes credential_exposure. Code that
  compares the old strings stops matching, with no error.

  In the SDK libraries and the CLI, the beta method and command that write a
  plugin's installation setting are renamed from set to update, the name they
  have outside beta.

  Names with the word sha now follow each language's spelling of SHA: commit_sha
  and last_sync_read_sha on plugin marketplaces, and sha on the beta Managed
  Agents commit checkout.

* **api:** add telemetry_destination_id to the telemetry destination delete response and deprecate id
* **api:** add the mcp_server_name_invalid error code
* **api:** filter the API key list by type and principal, list Admin API keys, and add `key_type`
* **api:** read, update and delete Admin API keys
* **api:** report automatic approvals of spend-limit increases
* **client:** add the refusal category to OpenTelemetry spans
* **types:** accept a plain map for a custom tool's input schema


### Bug Fixes

* **api:** accept null traces when creating telemetry destinations
* **api:** document the storage_quota_exceeded error on Skills uploads
* **client:** keep the API key out of header errors

  The `TypeError` for a header value with a line break or another invalid character now gives the header's name and leaves out the value.

* **helpers:** keep a schema's keywords when its `type` is a list

  The output format helpers treated `{ type: ['object', 'null'], properties: { ... } }` as a schema with no known type. They moved `properties`, `required`, `format` and `minItems` into the description and left out `additionalProperties: false`, so the API rejected a nullable object. Each type named in the list now gets the handling it gets on its own, and `type` is still sent as the list you wrote. Two things are handled as before: a list beside `anyOf`, `oneOf` or `allOf`, and the `items` of a list that names `array`, which stay in the description.

  The schema sent for such a field changes, so answers can change. A property with no `type` under such a field now throws, as it already does under `type: 'object'`.

* **streaming:** throw errors that arrive between reads when iterating MessageStream and BetaMessageStream
* **tools:** delete `old_str` when the memory tool's `str_replace` gets no `new_str`
* **tools:** find an `old_str` that spans lines in the memory tool's `str_replace`
* **tools:** keep every edit when memory tool calls run at the same time

  `BetaLocalFilesystemMemoryTool` now runs `create`, `str_replace`, `insert`, `delete` and `rename` one at a time, in the order they were called.

* **tools:** reject an `old_str` that appears twice on one line in the memory tool's `str_replace`

  It used to replace the first one. An empty `old_str` now only works on an empty file.

* **tools:** reject the tool runner's done() when its loop is left over a failed stream


### Chores

* **api:** deprecate three delivery_health fields on telemetry destinations
* **docs:** clarify when thinking deltas include estimated_tokens
* **internal:** change how the dev container sets TLS for Node.js
* **internal:** keep sq out of the dev container
* **internal:** read boolean client options from the environment in one way
* **internal:** remove an unused lint exception
* **internal:** remove unused Deno build files
* **internal:** rename tracing internals
* **internal:** run the ecosystem tests workflow only in anthropics/anthropic-sdk-typescript
* **internal:** shorten an import alias
* **internal:** shorten two signatures in the tracing module
* **internal:** split up long statements in the logger, tracing and tests
* **internal:** stop a random test failure when a thread resumes as a tool call ends
* **internal:** tidy tests and tool configs
* **internal:** use newer TLS settings in CI
* **internal:** use newer TLS settings in the dev container


### Documentation

* **helpers:** fix the example in the `beta.messages.parse()` doc comment

## [1.20.0](https://github.com/anthropics/anthropic-sdk-typescript/compare/sdk-v1.19.0...sdk-v1.20.0) (2026-12-10)

### Features

* **api:** add claude.ai Project filtering and grouping to the usage and cost reports
* **api:** add delivery_health.traces to beta telemetry destinations
* **api:** add Project tag filtering and grouping to the usage and cost reports
* **api:** add support for Project tags in the Admin API


### Bug Fixes

* **client:** apply the request timeout to reading the response body
* **client:** record the created resource's ID on spans for union responses
* **credentials:** use `fetchOptions` for token requests

  A proxy or certificate set in `fetchOptions` now also applies when the client signs in with workload identity federation or a profile.

* **middleware:** include the request in errors from streams that ctx.parse() returns


### Chores

* **docs:** clarify plugin usage and unified chat counts in analytics
* **docs:** correct the descriptions of plugin warnings and `reach`

  A warning in a marketplace validation report can be a note that leaves nothing out of the plugin. The descriptions no longer say that every warning is something left out.

  A shell command marked with `!` in the text of a plugin's skills or commands can make the plugin's `reach` `privileged`. The description of `reach` now says so.

* **docs:** simplify descriptions of analytics counts
* **docs:** state the 456-day limit on how far back usage reports can start
* **internal:** fix a test that fails on some random data
* **internal:** support per-branch baselines in breaking change detection
* **internal:** tell reviewers how public names are cased


### Documentation

* **api:** clarify when linked_billing_required is returned

## [1.19.0](https://github.com/anthropics/anthropic-sdk-typescript/compare/sdk-v1.18.0...sdk-v1.19.0) (2026-12-09)

### Features

* **api:** add async tools and Managed Agents custom tool policies

  Adds `status` on tool results, the `wait_20261101` tool and `capabilities.async_tools`. Managed Agents gains `async_tools` on sessions and deployments, and `permission_policy` on custom tools.

* **api:** add Claude Tag Bundle repositories and plugins endpoints
* **api:** add compliance_api_in_use error for compliance settings updates
* **api:** add Connectors, Connector Requests and Connector Request Blocks to the Admin API
* **api:** add cryptanalysis refusal category
* **api:** add error codes for JSON value and document text limits
* **api:** add session error types for images and documents that an agent went on without
* **api:** add support for reading and replacing the IP allowlist
* **api:** add the baa_confirmation_required error to workspace create and update
* **api:** add the inference_geo_required error code to messages
* **api:** add the linked_billing_required error code
* **api:** add the media_download_failed and media_processing_failed error codes
* **api:** name the compliance review case action refusal
* **client:** support using the client's error classes as types
* support importing package.json from each package


### Bug Fixes

* **client:** end streams that receive no data for 5 minutes

  Set `streamIdleTimeout` on the client or a request to change the limit, or to `null` to turn it off.

* **client:** support bundling for platforms other than node and browser
* **helpers:** throw a clear error when a Zod 3 schema is passed to the Zod helpers
* **streaming:** abort the request as soon as `toReadableStream()` is cancelled
* **threads:** keep threading when `thread_not_found` follows a change to the request
* **types:** type the input of beta server tool use blocks as unknown


### Performance Improvements

* **client:** read large Message Batches results faster


### Chores

* **api:** remove retired Claude Mythos Preview model
* **docs:** add deprecation messages to deprecated fields
* **docs:** clarify what the Analytics file count includes
* **docs:** clarify when a plugin's skill name is already taken
* **docs:** drop workspace removal advice from telemetry destinations
* **docs:** say that Managed Agents keeps queued messages after an error
* **docs:** use valid dates in Analytics API examples
* **internal:** let middleware send a request as a call of its own
* **internal:** use the current names of the tool use block types


### Documentation

* **api:** list the supported order_by values for the analytics endpoints
* **api:** name the action that a compliance review case records
* **api:** say what to check when storage_not_ready lasts
* **computer-use:** have the sample confirm ask before a click, scroll or drag presses a key
* name the current permission for detaching External Storage
* tell contributors to keep documentation out of the README

## [1.18.0](https://github.com/anthropics/anthropic-sdk-typescript/compare/sdk-v1.17.0...sdk-v1.18.0) (2026-12-07)

### Features

* **api:** add plugin_id to organization skills analytics
* **api:** add policy attestations and eligibility lists to beta user profiles

  The beta user profiles resource no longer sends a beta value by default and has the same fields as the generally available resource, plus policy_attestations. It keeps the enrollment URL method.

  Added: policy_attestations, eligibility list methods (list, retrieve, download), programs, enforcement_status, enforcement_actions and a filter on enforcement status when listing.

  Removed: trust_grants and its type, external_id and external_user_onboarded_at. Use programs, external_user_details.reference_id and external_user_details.onboarded_at.

  To read or write policy_attestations, pass the beta value platform-efs-attestation-2026-11-05. Each value is an object, or null to withdraw it. The eligibility list methods send that beta value themselves. Passing user-profiles-2026-08-18 or user-profiles-2026-09-04 returns that older format, which these types do not describe.

* **api:** add storage_capacity_reached error code on workspaces
* **api:** add typed errors for the eligibility list methods
* **api:** add user_profile_ids filter to list workspaces


### Bug Fixes

* **client:** finish a call whose middleware stops reading a parsed stream early
* **client:** hide sensitive values when a response is printed

  A response property that the API marks as sensitive now prints `REDACTED` in `console.log` and `util.inspect`. Reading it still returns its value.

* **client:** let middleware retry after a timeout, and stop retrying errors that middleware or `prepareRequest` throws
* **client:** raise APIConnectionError when a connection drops on Cloudflare Workers or Bun 1.3

  On these runtimes, a connection that dropped part-way through a response raised the runtime's own error, and the request was not retried.
  It now raises `APIConnectionError`, with the original error as its `cause`, and is retried as on other runtimes.
  On every runtime, `Stream.fromReadableStream()` now raises it too when the stream that it reads is cut off.
  `APIConnectionError` is also an `APIError`. Code that reconnects unless the error is an `APIError` should check for `APIConnectionError` first.

* **client:** raise APIConnectionError when a token request loses its connection

  A request for an access token, for workload identity federation or a saved login, used to raise `WorkloadIdentityError` when it couldn't reach the token endpoint, and the runtime's own error, which on Node is `TypeError: terminated`, when the connection dropped part-way through the response.
  It now raises `APIConnectionError`, with the original error as its `cause`.
  The `cause` is left out if the request never got a response and the base URL holds an `@`, because the error can quote the URL and its password.
  Code that catches `WorkloadIdentityError` to handle a failed connection should check for `APIConnectionError` instead.
  A token request that the token endpoint refuses still raises `WorkloadIdentityError`.

* **client:** trace when the application has another version of `@opentelemetry/api`

  If two versions of `@opentelemetry/api` are installed, for example 1.9 for your OpenTelemetry packages and 1.10 for the SDK, the SDK could create no spans and send no trace context headers. It now uses the tracer provider, context manager and propagator that your application registered, so those spans and headers start after upgrading. To disable them, pass `openTelemetry: false` to the client or set `ANTHROPIC_OPEN_TELEMETRY=false`.

* **environments:** fail a `write` or `edit` that the memory store does not save

  In the environment worker, a `write` or `edit` of a memory file now uploads the content first. If the store refuses it, another session changed the memory, or the store does not confirm the upload within 30 seconds, the call returns an error with the reason. The change is then not made to the file. After a conflict, the worker downloads the other session's version at once. If the store saved an upload that it did not confirm, the next sync downloads that version.

  The call also fails for the store's `.anthropic-memory-store` file under any spelling of its name, a path with a backslash, and a folder that lost that file. A memory whose name is another spelling of `.anthropic-memory-store` no longer syncs. A memory file written by `write` or `edit` is readable only by its owner.

  After the first download, each try of a background sync request now times out after 30 seconds, even if the client's `timeout` is longer.

* **environments:** protect memory folders and read-only directories from paths with another spelling

  Some disks find a file under several spellings of its name. The macOS default ignores letter case, for example. A `write` or `edit` now fails for a path that the disk puts in a memory folder or in one of `readOnlyRoots` under another spelling. While one of those folders cannot be looked up, every `write` and `edit` fails. On a disk that ignores letter case, a write to `NOTE.md` updates the memory `note.md`.

  On an HFS+ disk, the lookup of `rg` and the `downloadDir` check of `BetaNodeFilePolicy` now also recognize a directory by a name that differs only in characters that the disk ignores.

* **environments:** report memory files that are not saved after `bash`

  After a `bash` command, the environment worker uploads the memory files that changed and waits at most 5 seconds for that. The result of the call then ends with a list of the memory files that are not saved, with the reason for each. A file is listed again only if it or its reason changes.

  An uploaded memory file now keeps its byte-order mark.

* **pagination:** auto-paging continues past an empty page while last_id is set
* **streaming:** stop an aborted stream from hanging on Node 22
* **tools:** raise APIConnectionError when a skill download loses its connection

  A connection that drops while `extractSkillArchive()` reads the download used to raise the runtime's own error, which on Node is `TypeError: terminated`.
  It now raises `APIConnectionError`, with the original error as its `cause`.
  Code that looks for the old error around that call should check for `APIConnectionError` instead.
  `setupSkills()` still logs the failure and goes on to the next skill.

* **tools:** return images and PDFs from the agent toolset read tool as content blocks

  The `read` tool used to return a PNG, JPEG, GIF, WebP or PDF file as garbled text. It now returns an `image` or `document` block, and takes the media type from the file's first bytes, so a text file named `.png` is still read as text. Two new options on `AgentToolContext` cap the size of these files: `maxImageBase64Bytes` (5 MiB by default) and `maxPdfBytes` (20 MiB by default).

  `read` and `edit` now refuse text that isn't valid UTF-8. `read` used to return it with the invalid bytes replaced, and `edit` used to save the file that way. Both check the whole file, except that a `read` with `view_range` of a file over the size cap checks only the selected lines.


### Chores

* **docs:** clarify that a service account's roles limit its org:admin token
* **docs:** clarify when a user profile can be deleted
* **docs:** correct the availability note on the project usage endpoint
* **docs:** reword Claude Code managed settings descriptions
* **docs:** update telemetry destination descriptions
* **internal:** print an edited copy of a response with its own values
* **tests:** use the API examples' values for maps of any values in generated tests


### Documentation

* **api:** say which user a compliance review item's actor names


### Refactors

* **client:** generate the middleware code

## [1.17.0](https://github.com/anthropics/anthropic-sdk-typescript/compare/sdk-v1.16.0...sdk-v1.17.0) (2026-12-03)

### Features

* **api:** add the beta analytics list of projects in the new projects experience
* **api:** add the organization_url_fetch_disabled error code
* **client:** throw CredentialsError when no credentials are found


### Bug Fixes

* **client:** name the host, cause and timeout in connection error messages
* **client:** resend a request in the async context of the call that made it
* **client:** retry when the connection drops part-way through a response

  A connection that drops while a response body is read used to fail the call at once with the runtime's own error, which on Node is `TypeError: terminated`.
  The request is now sent again, as after other connection errors and within `maxRetries`, and once retries run out the call raises `APIConnectionError` with the original error as its `cause`.
  This applies where the drop is reported as a `TypeError`, as on Node; a runtime or a custom `fetch` that reports it another way still fails the call at once with that error.
  This can repeat a POST that already succeeded, because the response that was cut may have been a 2xx; set `maxRetries: 0` on the client or on the request to turn it off.
  The request is not sent again when the response has `x-should-retry: false`, after `.asResponse()`, or for a stream or a binary response.

* **client:** stop a kept promise from holding on to the request body
* **client:** use the API's error message, not the whole response body, as the error message

  The message also shows the error code, request ID, request path and error type, then any further error details. `APIError` has a new `request` property with the method and URL of the failed request. On a client that rewrites the URL, such as the Bedrock and Vertex clients, both show the URL that was requested.

* **credentials:** keep a base URL's password out of token endpoint errors
* **deps:** keep standardwebhooks below 1.4.0

  1.4.0 makes bundles that esbuild builds as ESM for Node crash when they load.

* **helpers:** keep a description that sits beside a $ref

  The output format helpers dropped a `description` written next to a `$ref`. That is where zod puts `.describe()` on a schema used more than once and, on zod 4.3.2 or newer, on an `.optional()` or `.default()` field. The schema sent for such a field now has it, so answers can change. A changed `output_config.format` also invalidates any prompt cache for that conversation thread, once.

  The SDK now sends these descriptions, so the API can reject one schema that it accepted before: an `allOf` whose members give one key the same `$ref` but different descriptions. It comes from a hand-written schema or, on zod 4.4 or older, from `.and()` of two objects that share a schema. When they don't share it, the API already rejects the different descriptions. Use the same description in each member, or `.extend()` in place of `.and()`.

* **streaming:** raise APIConnectionError when batch results are cut off

  A connection that drops while the results of `messages.batches.results()` are iterated used to raise the runtime's own error, which on Node is `TypeError: terminated`.
  It now raises `APIConnectionError`, with the original error as its `cause`, after every complete result has been yielded.
  Code that looks for the old error around that loop should check for `APIConnectionError` instead.
  The client does not send the request again.

* **streaming:** raise APIConnectionError when the connection drops mid-stream

  A connection that drops while a stream is read used to raise the runtime's own error, which on Node is `TypeError: terminated`, and `messages.stream()` reported it as a plain `AnthropicError` with that message.
  Both now raise `APIConnectionError`, with the original error as its `cause`.
  Code that looks for the old error around a stream should check for `APIConnectionError` instead.
  The client does not send the request again for a stream it has handed to the caller.

* **tools:** give the model the whole error message when the API refuses a tool's result

  The session tool runner's error result has the error's `message`, which also shows the error code, request ID, path, type and details. It had only the status and the API's own message.

* **tools:** refuse a `replace_all` edit whose result is over the file size limit

  This applies to a `replace_all` edit of two or more matches. The limit is `maxFileBytes`, 256 KiB by default, and the file is left unchanged.


### Performance Improvements

* **client:** read Message Batches results faster
* **tools:** read only tool and status events from a session's history
* **tools:** skip unused system/tools serialization in unthreaded tool runs


### Chores

* **docs:** clarify what a federation rule's match must contain
* **docs:** update example request bodies
* **docs:** use example.com in example email addresses
* **tests:** give each ecosystem upload test its own file


### Documentation

* **api:** clarify that max_tokens applies to each model call
* **api:** clarify when SCIM-provisioned RBAC groups can be changed
* **api:** say to retry storage_not_ready in a minute

## [1.16.0](https://github.com/anthropics/anthropic-sdk-typescript/compare/sdk-v1.15.0...sdk-v1.16.0) (2026-12-01)

### Features

* **api:** add support for Claude Managed Agents on Amazon Bedrock
* **api:** add the storage_not_ready error code
* **tools:** add `maxConcurrentCalls` to the session tool runner and the environment worker

  With a value above 1, or `null` for no limit, the calls of different session threads run concurrently. Calls still run one at a time by default.


### Bug Fixes

* **environments:** claim a work item before serving it and do not stop items whose lease was lost

  - The poller's `autoStop` now sends a force stop.
  - `handleItem()` logs a failure instead of throwing it if the lease was lost. `run()` resolves when its signal was aborted.
  - Memory files are also uploaded when the session goes idle, and the skills of subagents are downloaded too. Of two skills with one name, the first is kept (was the last).

* **tools:** kill what the `bash` tool's shell started, and save long output to a file

  - A timeout or an abort kills the shell and its background jobs. Once a shell has ended, `bash` refuses calls until one passes `restart`.
  - A command may run for 295 seconds (was 120). Output is stdout and then stderr (stderr first for a failed command), cut after 30,000 characters (was the last 100 KiB), with the path of a file that has the rest.
  - `read` asks for a `view_range` above 110,000 bytes (was 256 KiB).
  - `new BashSession()` throws if the shell cannot start.

* **tools:** run only the session tool calls that the session is waiting on

  - The `signal` of a running tool is aborted when the session no longer accepts its result or the runner stops. The tool timeout is 325 seconds (was 120).
  - `bash` keeps one shell for each session thread.
  - A permanent API error from reading the session, such as the 404 for a deleted session, is thrown.

* **tools:** wait at most 150 seconds for a cancelled tool when the session tool runner stops

## [1.15.0](https://github.com/anthropics/anthropic-sdk-typescript/compare/sdk-v1.14.0...sdk-v1.15.0) (2026-11-30)

### Features

* **api:** add api_key_requester_unconfirmed error code to the Admin API
* **api:** add error codes for cost report size limits
* **api:** add the user_profile_cleared error code to workspace updates


### Chores

* **api:** remove retired Claude Sonnet 4.5 models
* **docs:** clarify which speed needs the fast mode beta header
* **docs:** explain the compliance review policy category values

## [1.14.0](https://github.com/anthropics/anthropic-sdk-typescript/compare/sdk-v1.13.0...sdk-v1.14.0) (2026-11-24)

### Features

* **api:** add Google-managed data controls for Google Cloud projects
* **api:** add Google-managed data controls for user profiles
* **api:** add support for compliance review cases, notices, and items


### Chores

* **docs:** name both causes of the tool use limit error
* **docs:** update example workspace and API key IDs

## [1.13.0](https://github.com/anthropics/anthropic-sdk-typescript/compare/sdk-v1.12.0...sdk-v1.13.0) (2026-11-23)

### Features

* **api:** add an error code to Message Batches creation
* **api:** add External Storage to the Admin API beta
* **api:** add webhook events for external storage failure and recovery


### Bug Fixes

* **api:** type beta batch request params as message create params


### Chores

* **api:** mark Claude Opus 4.5 as deprecated (end-of-life January 22, 2027)
* **client:** read deprecated models from generated data and warn on claude-mythos-preview again
* **docs:** clarify when plugin archive downloads are recorded and who gave a share
* **docs:** correct organization-type notes in usage and cost reports
* **docs:** describe the user profile endpoints and link to the guide
* **docs:** use realistic example values in more request bodies


### Documentation

* **api:** shorten the human_review description

## [1.12.0](https://github.com/anthropics/anthropic-sdk-typescript/compare/sdk-v1.11.0...sdk-v1.12.0) (2026-11-20)

### Features

* **api:** add the image_dimensions_too_large error code


### Bug Fixes

* **client:** merge ANTHROPIC_CUSTOM_HEADERS with Headers or pairs in defaultHeaders


### Chores

* **docs:** clarify billing_policy in batches and two billing errors

## [1.11.0](https://github.com/anthropics/anthropic-sdk-typescript/compare/sdk-v1.10.0...sdk-v1.11.0) (2026-11-19)

### Features

* **api:** add Claude Code managed settings to the Admin API
* **api:** add the sandbox_egress_restricted error to Admin API plugin methods


### Performance Improvements

* **client:** speed up streaming of large events


### Chores

* **docs:** explain how the input-token rate limit types differ
* **docs:** name Claude Security in the usage and cost report descriptions
* **docs:** note that a Google Cloud external key's provider and key_name can't be changed

## [1.10.0](https://github.com/anthropics/anthropic-sdk-typescript/compare/sdk-v1.9.0...sdk-v1.10.0) (2026-11-17)

### Features

* **api:** add beta support for the billing_policy request parameter
* **api:** add contract_spend_limit_reached error code to messages
* **api:** add error codes for linked billing refusals
* **api:** add the user_profile_billing_not_authorized error code
* **api:** add webhook events for external key failure and recovery


### Bug Fixes

* **tools:** keep the session tool runner's maxIdleMs countdown running when a session thread terminates

  If the runner fails to read the session's event history after a reconnect, a termination that then arrives on the event stream still cancels the countdown, until the next idle or successful read.

* **tools:** stop EnvironmentWorker from running tools for a terminated session

  For a terminated session, the worker now force-stops the work item right after it retrieves the session, before it downloads skills or memory stores. It no longer throws `SessionMemoryError` for such a session. The API reports an archived session as `terminated`.

* **tools:** stop the session tool runner from running the tool calls of a terminated session thread

  The runner also stops waiting for a confirmation of these calls and no longer yields them, including a denied call (`confirmation: 'deny'`) and a call to a tool that it does not own. A call that the runner starts before it reads the session thread's `session.thread_status_terminated` event still runs to the end, and the runner yields it with `posted: false` when the API refuses the result.


### Chores

* **api:** rename error data models, deprecating the old names
* **docs:** clarify which AWS KMS keys a workspace can use on Claude Platform on AWS
* **docs:** clarify which credential work get, update and list accept
* **docs:** clarify which uploads a plugin pin holds back
* **docs:** note that a plugin scan's reason also covers errored scans

  `content_scan.reason` on an errored scan now says why there is no verdict. It is not a security finding, so code that treats any `reason` as a concern should also check `status`.

## [1.9.0](https://github.com/anthropics/anthropic-sdk-typescript/compare/sdk-v1.8.0...sdk-v1.9.0) (2026-11-16)

### Features

* **api:** add source and error codes to the RBAC Role read endpoints
* **api:** add Update Bundle, which sets a Claude Tag Bundle's instructions, and return instructions on Bundle


### Bug Fixes

* **helpers:** keep $schema out of the transformed schema description
* **streaming:** reject characters that aren't JSON in streamed tool input

  The lenient parser for streamed tool input used to skip characters and words that aren't JSON, such as a comment, and to join numbers such as `12 3`, so it could return a value that the text doesn't contain. It now rejects such text, and a stream with such tool input fails with an error, as it already did for a bad escape or a missing comma. Valid and truncated JSON parse as before.

* **tools:** bound the grep tool's search at 60s where ripgrep is missing, and keep its regex off the main thread
* **tools:** compare directory names exactly when confining file paths on Windows
* **tools:** fully resolve file tool paths that pass through a dangling symlink
* **tools:** ignore ripgrep config files in the agent toolset grep tool
* **tools:** leave symlinks that point outside /memories out of listings
* **tools:** normalize file modes of extracted skill files

  Extracted files now get `0644`, or `0755` if any execute bit is set, in `0700` directories, whatever the archive recorded. The system `tar` must accept `--no-same-owner` and `--no-same-permissions`.

* **tools:** pass over a tar or unzip inside the directories the agent toolset's file tools can write

  `setupSkills` takes `tar`, `unzip` and a helper that `tar` starts, such as `gzip`, only from the `PATH` entries outside `workdir` and `allowedRoots`, and passes over a link that leads inside them. A host whose only `tar` or `unzip` is inside those directories can no longer download skills until one is installed outside. Only when no `PATH` entry is outside them, as with a `workdir` of `/`, is all of `PATH` still searched. A `tar` or `unzip` that fails now rejects with an `AnthropicError`.

* **tools:** pass over an rg inside the directories the agent toolset's file tools can write

  `grep` passes over an `rg` that resolves to somewhere inside `workdir` or `allowedRoots`. It uses the next `rg` on `PATH`, or the built-in search when there is none. With a `workdir` that holds every `rg` on the host, such as `/`, every search is a built-in search. `rg`, and the `tar` and `unzip` that extract skills, no longer get the `ANTHROPIC_*` variables of the process, like the shell of `bash`.

* **tools:** read memory files only through the path that was validated
* **tools:** stop looking for rg, tar and unzip in the current directory
* **tools:** stop the grep tool's built-in search at a NUL byte in a file

  The built-in search of `grep` reads no further into a file once it meets a NUL byte, much as ripgrep does. A very large binary file with no line break used to end the process with an uncaught `RangeError`.


### Chores

* **api:** deprecate old beta header values

  The API still accepts these values, but a later release removes them from the SDKs. Delete `prompt-caching-2024-07-31`, `pdfs-2024-09-25`, `token-counting-2024-11-01`, `token-efficient-tools-2025-02-19`, `extended-cache-ttl-2025-04-11`, `cache-diagnosis-2026-04-07` and `ce-user-management-2026-07-13` from your requests. `files-api-2025-04-14` and `skills-2025-10-02` select the beta response shapes, so follow the Files API and Skills migration guides before you delete them.

  In C#, the `AnthropicBeta` enum's members have new numbers, so code compiled against an earlier SDK version sends a different beta value, with no error, until you rebuild it.

* **api:** stop sending an old beta header on batch requests

  `beta.messages.batches` no longer sends `message-batches-2024-09-24`, which the API doesn't need. If your client sets a default `anthropic-beta` header, these requests now send it, where in some SDKs the old value replaced it. The API still accepts the old value. If you set it yourself, delete it: a later release removes it from the SDKs.

* **docs:** add an example value for the workspace name
* **docs:** clarify when the auto permission policy denies a tool call
* **docs:** clarify which workspaces an external key can be attached to
* **docs:** recommend multiagent_20261001 over the coordinator type
* **docs:** say when organization_id is required on plugin reads

## [1.8.0](https://github.com/anthropics/anthropic-sdk-typescript/compare/sdk-v1.7.0...sdk-v1.8.0) (2026-11-10)

### Features

* **api:** add Claude Tag metrics to the analytics summaries and users reports
* **api:** add reply_mode to Claude Tag Slack channel settings


### Chores

* **docs:** clarify display_name for RBAC Roles created by Anthropic
* **docs:** clarify plugin delete and skill name conflict descriptions
* **docs:** clarify when to omit user_profile_id on external keys
* **docs:** note that Claude Tag settings accept self-hosted runner pools


### Documentation

* **examples:** show multiagent when creating a Managed Agents agent

## [1.7.0](https://github.com/anthropics/anthropic-sdk-typescript/compare/sdk-v1.6.0...sdk-v1.7.0) (2026-11-09)

### Features

* **api:** accept user_profile.program_status_updated on organization webhook endpoints
* **api:** add claude-fable-5-2 and claude-mythos-5-2
* **api:** add parent organization filtering and grouping to the usage and cost reports
* **api:** add the sandbox_egress_restricted error to Admin API write methods
* **api:** add the user_profile.program_status_updated webhook event


### Bug Fixes

* **client:** include the body of a failed response in debug logs
* **helpers:** keep const and enum in structured output schemas


### Chores

* **api:** remove some error detail types and update descriptions
* **docs:** say when a work heartbeat does not compare its value
* **internal:** add this repository's review rules


### Documentation

* **client:** list error code types in api.md
* **client:** say where the default logger writes and how to log to stderr
* **helpers:** import from zod/v4 in the examples, for Zod 3.25 users


### Refactors

* **client:** declare the name of every AnthropicError subclass the same way

## [1.6.0](https://github.com/anthropics/anthropic-sdk-typescript/compare/sdk-v1.5.0...sdk-v1.6.0) (2026-11-05)

### Features

* **api:** add error code for ramp limit errors
* **api:** add error codes for External Key validation failures
* **api:** add support for signing organization members out everywhere


### Bug Fixes

* **client:** set the name of each error to its class name
* **client:** set the name of WorkloadIdentityError


### Chores

* **docs:** describe the type and message of API errors
* **internal:** generate the OpenTelemetry span attribute tables
* **internal:** tell contributors when a runtime type check belongs


### Documentation

* add the rules the SDKs share to CLAUDE.md
* **client:** describe the type, message, code and details of API errors
* **client:** list each method's errors without their descriptions

## [1.5.0](https://github.com/anthropics/anthropic-sdk-typescript/compare/sdk-v1.4.0...sdk-v1.5.0) (2026-11-04)

### Features

* **api:** add error details types and new error type values
* **api:** add ids filter to list workspaces
* **client:** add error classes for HTTP statuses and API error codes, and apiMessage, errorCode and details on APIError


### Bug Fixes

* **api:** capitalize CMEK in error details type names
* **api:** move some error details types to the resource they describe
* **client:** reject path parameters like ";x", ".;x" and "..;x"
* **tools:** keep the memory tool from renaming or deleting the /memories directory


### Performance Improvements

* **streaming:** decode server-sent events once per chunk


### Chores

* **api:** update example values for pattern-constrained string fields
* **docs:** clarify plugin reach values
* **docs:** clarify plugin version description and plugin reach
* **docs:** clarify plugin version description length
* **docs:** clarify some API field descriptions
* **docs:** clarify three error descriptions
* **docs:** clarify which blocks to send back around a fallback block
* **docs:** correct Claude Tag direct message notes in usage reports
* **docs:** reword Dream and RBAC role permission descriptions
* **docs:** update the telemetry destination headers description
* **docs:** use the Claude Platform name in analytics filter docs
* **internal:** accept changelog entry files in the changelog check
* **internal:** ignore changelog entry files
* **internal:** simplify how error classes read the response body


### Documentation

* **api:** show each field's own description for `speed`
* clean up escapes and code spans in doc comments
* fix examples that leave out a required params argument

## [1.4.0](https://github.com/anthropics/anthropic-sdk-typescript/compare/sdk-v1.3.0...sdk-v1.4.0) (2026-11-02)

### Features

* **api:** add GA methods for analytics, spend limits and RBAC
* **api:** add named beta types for unified metrics and RBAC delete responses
* **api:** add shared analytics order and increase request actor types
* **api:** add tool_use_limit_reached_error and compaction_limit_reached_error session error types
* **api:** add types for analytics group_by and spend limit period filters
* **api:** add user_profile_id to External Keys and Workspaces


### Bug Fixes

* **api:** make spend_limit nullable in the spend limit increase request approve response
* **api:** require always-sent analytics fields and drop the unused project product field


### Chores

* **ci:** install only the headless Chromium shell in the browser ecosystem tests
* **ci:** remove unused build upload steps
* **docs:** clarify the Slack channel id description
* **docs:** clarify what disabling the Compliance API stops
* **docs:** clarify what the capability_access_all role action grants
* **docs:** link Dreams model fields to the supported models section
* **docs:** update example user ID in Admin API examples
* **internal:** add a section for each repository's own review rules
* **internal:** plainer wording in worker comments
* **internal:** type-check the published declarations of every subpackage

### Documentation

* add a description to the AnthropicBeta type
* **examples:** keep the message threads example valid on Sonnet 5.5
* **examples:** use current model IDs
* **readme:** point to the docs site for documentation

## [1.3.0](https://github.com/anthropics/anthropic-sdk-typescript/compare/sdk-v1.2.0...sdk-v1.3.0) (2026-10-23)

### Features

* **api:** add Claude Tag endpoints for Claude Enterprise organizations


### Bug Fixes

* **client:** link the long-request error messages to the SDK documentation


### Chores

* **client:** stop sending query params hardcoded in endpoint paths
* **docs:** improve the descriptions of the code execution tool and its encrypted results
* **docs:** reword work queue, skill and external key descriptions
* **docs:** update descriptions of the per-user usage and cost reports
* **internal:** carry endpoint path query params to the request layer
* **internal:** check the repository by owner and public name in workflows
* **internal:** read the beta route qualifier instead of the beta=true query
* **internal:** remove preview build upload from CI
* **internal:** stop expecting the beta query param in tests


### Documentation

* update the README and the example request

## [1.2.0](https://github.com/anthropics/anthropic-sdk-typescript/compare/sdk-v1.1.0...sdk-v1.2.0) (2026-10-23)

### Features

* **api:** add support for message threads
* **api:** add usage and cost reports by dimension, mark older reports legacy


### Bug Fixes

* **tools:** copy the messages a tool runner is created with again
* **tools:** restore what the tool runner does after setMessagesParams() or pushMessages() in the loop body


### Chores

* **docs:** clarify plugin content scan and validation descriptions
* **docs:** clarify plugin served_version_pinned and updated_at
* **docs:** fix usage and cost report examples and ending_at docs
* **docs:** rate limit model lists vary by organization and workspace
* **internal:** rename the version manifest to .version-manifest.json
* **tests:** fix a retry count header test that could never fail

## [1.1.0](https://github.com/anthropics/anthropic-sdk-typescript/compare/sdk-v1.0.0...sdk-v1.1.0) (2026-10-21)

### Features

* **api:** add enforcement status, actions and filter to user profiles

## [1.0.0](https://github.com/anthropics/anthropic-sdk-typescript/compare/sdk-v0.137.0...sdk-v1.0.0) (2026-10-21)

### ⚠ BREAKING CHANGES

* **api:** add support for new API version 2026-10-21

### Features

* **api:** add a workspace_id filter and the usage_tier scope type to list spend limits
* **api:** add support for new API version 2026-10-21


### Chores

* **ci:** check the changelog of each package a pull request changes
* **internal:** specify which changelog a pull request updates


### Documentation

* **api:** remove outdated system role note from messages description

## [0.137.0](https://github.com/anthropics/anthropic-sdk-typescript/compare/sdk-v0.136.0...sdk-v0.137.0) (2026-10-20)

### Features

* **api:** add org webhook endpoints and user profile enforcement events


### Chores

* **ci:** run the changelog check on a standard runner
* **tests:** make credential tests independent of the caller's environment

## [0.136.0](https://github.com/anthropics/anthropic-sdk-typescript/compare/sdk-v0.135.0...sdk-v0.136.0) (2026-10-20)

### Features

* **api:** add data_refreshed_at and has_more to analytics report pages
* **api:** add workspace rate-limit updates to the Admin API
* **api:** make User Profiles generally available
* **client:** yield server-sent events with unrecognized event names
* **tools:** accept every tool definition field in the tool helpers


### Bug Fixes

* **client:** treat x-amz-security-token as a sensitive header
* **tools:** keep $ sequences literal in memory tool str_replace


### Chores

* **ci:** skip the changelog check on draft pull requests
* **docs:** add credential expiry descriptions to the Managed Agents API reference
* **docs:** add Messages API request descriptions
* **docs:** correct plugin manifest_version and reach descriptions
* **docs:** improve Managed Agents memory store descriptions
* **docs:** improve Managed Agents vault and credential descriptions
* **internal:** bump playwright-core in the browser ecosystem tests
* **tests:** cover OpenTelemetry failures, propagation and environment variables

## [0.135.0](https://github.com/anthropics/anthropic-sdk-typescript/compare/sdk-v0.134.0...sdk-v0.135.0) (2026-10-15)

### Features

* **api:** add between_tools to thinking types in model capabilities
* **api:** add the speed parameter and usage.speed to Messages
* **api:** return a Console organization's usage-tier spend cap as a read-only spend limit


### Bug Fixes

* **client:** close streams dropped without being read to the end
* **client:** keep an unread JSONL response open while it is held


### Chores

* **ci:** speed up breaking change detection
* **docs:** describe headers on Managed Agents and telemetry endpoints


### Documentation

* **api:** note that some models need a beta header to use speed

## [0.134.0](https://github.com/anthropics/anthropic-sdk-typescript/compare/sdk-v0.133.0...sdk-v0.134.0) (2026-10-14)

### Features

* **api:** add execution_identity to Managed Agents agents
* **api:** add organization_type_not_supported error to spend limit lists
* **api:** add telemetry destination test endpoint
* **api:** add telemetry destinations to the Admin API
* **client:** add native support for OpenTelemetry tracing

  If your app registers a global tracer provider, the SDK will create spans with it after upgrading, and they'll be exported with the rest of your traces. Requests will also get trace context headers from the global propagator. To disable, pass `openTelemetry: false` to the client or set `ANTHROPIC_OPEN_TELEMETRY=false`. Learn more in the [documentation](https://platform.claude.com/docs/en/manage-claude/opentelemetry/sdk).


### Bug Fixes

* **api:** rename telemetry destination test response model
* **client:** close an unread stream that was dropped while tracing is on
* **client:** don't follow redirects on token requests
* **client:** treat proxy-authorization as a sensitive header


### Bug Fixes

* **streaming:** tolerate unknown event types in MessageStream and BetaMessageStream
* **streaming:** stop throwing "Unexpected event order" for an event before message_start
* **streaming:** yield events that arrive before message_start when iterating MessageStream and BetaMessageStream


### Chores

* **docs:** correct prefill, thinking, fallback and model descriptions
* **docs:** document the scope required to assign the managed role
* **docs:** update model examples
* include the license files in the published packages
* **internal:** narrow the tripwire test rule in the contributor guides
* **internal:** remove `@internal` tag from a type that public types reference
* **internal:** remove file-level `@internal` tags from toolset modules
* **internal:** strip `@internal` declarations from published types
* **internal:** type-check the built declarations in lint


### Documentation

* **api:** clarify when custom tool results can be sent
* **api:** say is_enabled is always true for user spend limits
* move more shared rules into the shared part of CLAUDE.md
* show examples of streaming-only methods iterating the stream

## [0.133.0](https://github.com/anthropics/anthropic-sdk-typescript/compare/sdk-v0.132.1...sdk-v0.133.0) (2026-10-09)

### Features

* **api:** add types for the Chat and Cowork unified analytics metrics
* **api:** add workflows, multiagent configuration and thread status filtering to Managed Agents


### Chores

* **internal:** remove the next branch rule from CLAUDE.md

## [0.132.1](https://github.com/anthropics/anthropic-sdk-typescript/compare/sdk-v0.132.0...sdk-v0.132.1) (2026-10-08)

### Bug Fixes

* **client:** throw before sending a request with an empty path parameter


### Chores

* **ci:** check that pull requests update the changelog
* **ci:** publish every package from the publish workflow
* **docs:** note that listing Claude Console spend limits is in early access


### Documentation

* split CLAUDE.md into shared, TypeScript, and repository rules

## 0.132.0 (2026-10-07)

Full Changelog: [sdk-v0.131.0...sdk-v0.132.0](https://github.com/anthropics/anthropic-sdk-typescript/compare/sdk-v0.131.0...sdk-v0.132.0)

### Features

* **api:** add claude-haiku-5-5 and typed computer and browser toolset tool calls ([1fd8261](https://github.com/anthropics/anthropic-sdk-typescript/commit/1fd826175b5742df1dc9fd69db708be1434fdc15))
* **api:** add disabled to thinking types in model capabilities ([2b75b49](https://github.com/anthropics/anthropic-sdk-typescript/commit/2b75b497792ab23c7cac350829354a0027a93246))
* **api:** add display_name to RBAC roles and deprecate name ([7735ac3](https://github.com/anthropics/anthropic-sdk-typescript/commit/7735ac3d2823c6d74377269772a5ae2b1ed939dc))
* **api:** add include_default parameter to list workspaces ([c4019df](https://github.com/anthropics/anthropic-sdk-typescript/commit/c4019df3ad38e1ce985c1d8177c815ae36528d61))
* **api:** add lifecycle stage fields and filter to /v1/models ([fe8a762](https://github.com/anthropics/anthropic-sdk-typescript/commit/fe8a762e0cdbc01aa2b4161865f44cdab70f502c))
* **api:** add line to model objects ([018aed4](https://github.com/anthropics/anthropic-sdk-typescript/commit/018aed463f7125ef7c8ee6eec2fd3610be585cc4))
* **api:** add url_sources to the Managed Agents web_fetch tool config ([2b75b49](https://github.com/anthropics/anthropic-sdk-typescript/commit/2b75b497792ab23c7cac350829354a0027a93246))
* **api:** add web search and code execution support to model capabilities ([2b75b49](https://github.com/anthropics/anthropic-sdk-typescript/commit/2b75b497792ab23c7cac350829354a0027a93246))


### Bug Fixes

* **api:** send the beta header by default when listing spend limits ([8f58ca4](https://github.com/anthropics/anthropic-sdk-typescript/commit/8f58ca41ae4097e82fe0efccfae94e0b7c5719b1))
* **client:** throw when a JSONL stream is iterated twice ([a34266c](https://github.com/anthropics/anthropic-sdk-typescript/commit/a34266cf1ed3483eae7d44d275f761ab29d79748))
* **tools:** keep a local edit made after a memory upload whose response was lost ([#893](https://github.com/anthropics/anthropic-sdk-typescript/issues/893)) ([2b75b49](https://github.com/anthropics/anthropic-sdk-typescript/commit/2b75b497792ab23c7cac350829354a0027a93246))


### Chores

* **api:** mark the Text Completions API as deprecated ([2b75b49](https://github.com/anthropics/anthropic-sdk-typescript/commit/2b75b497792ab23c7cac350829354a0027a93246))
* **docs:** correct example groups in rate limit list description ([f0e6394](https://github.com/anthropics/anthropic-sdk-typescript/commit/f0e63949cf58aeb877a9d695af519f29245522ef))
* **docs:** correct when usage and cost report data becomes final ([2b75b49](https://github.com/anthropics/anthropic-sdk-typescript/commit/2b75b497792ab23c7cac350829354a0027a93246))
* **docs:** describe a federation rule's target by its type ([2b75b49](https://github.com/anthropics/anthropic-sdk-typescript/commit/2b75b497792ab23c7cac350829354a0027a93246))
* **docs:** fix example IDs in sessions, agents and vault credentials ([2b75b49](https://github.com/anthropics/anthropic-sdk-typescript/commit/2b75b497792ab23c7cac350829354a0027a93246))
* **docs:** update Managed Agents multiagent and thread descriptions ([2b75b49](https://github.com/anthropics/anthropic-sdk-typescript/commit/2b75b497792ab23c7cac350829354a0027a93246))
* **docs:** update the activity summaries endpoint description ([24f13f2](https://github.com/anthropics/anthropic-sdk-typescript/commit/24f13f20aa606415f0906ce3d3331dcb80fc2247))
* **docs:** update the description of the Model line field ([e3bfc76](https://github.com/anthropics/anthropic-sdk-typescript/commit/e3bfc76831144a52d6b2dfa7153ae98bd2f849c9))
* **internal:** add REVIEW.md with review instructions ([2b75b49](https://github.com/anthropics/anthropic-sdk-typescript/commit/2b75b497792ab23c7cac350829354a0027a93246))
* **internal:** refactor deprecated models ([5927033](https://github.com/anthropics/anthropic-sdk-typescript/commit/59270330d1a1d68e469b06ece5e0819263e17877))
* **tests:** run tests skipped for a query param bug that is now fixed ([4c74721](https://github.com/anthropics/anthropic-sdk-typescript/commit/4c74721d93ea751758fb5eac987ea6541e8c64fa))
* **tests:** run tests that an older mock server could not serve ([8100a49](https://github.com/anthropics/anthropic-sdk-typescript/commit/8100a490769086b56775f3e4f8f1bff9ea678a02))
* **tests:** run the skipped MCP resource upload test ([#888](https://github.com/anthropics/anthropic-sdk-typescript/issues/888)) ([2b75b49](https://github.com/anthropics/anthropic-sdk-typescript/commit/2b75b497792ab23c7cac350829354a0027a93246))


### Documentation

* **api:** state the agent tools limit as 256 ([7d2a9ef](https://github.com/anthropics/anthropic-sdk-typescript/commit/7d2a9ef98f39602eaf8cef12ad3f9dfc20c7c839))
* **examples:** show initial_events when creating a Managed Agents session ([2b75b49](https://github.com/anthropics/anthropic-sdk-typescript/commit/2b75b497792ab23c7cac350829354a0027a93246))

## 0.131.0 (2026-09-30)

Full Changelog: [sdk-v0.130.0...sdk-v0.131.0](https://github.com/anthropics/anthropic-sdk-typescript/compare/sdk-v0.130.0...sdk-v0.131.0)

### Features

* **api:** add list spend limits endpoint ([cfb78c8](https://github.com/anthropics/anthropic-sdk-typescript/commit/cfb78c8dde70b5f9ea07bf2aebd3651282f2c9a8))


### Chores

* **client:** deprecate sonnet 4.5 ([d72cfaf](https://github.com/anthropics/anthropic-sdk-typescript/commit/d72cfaf6a551c75d54fad0538fb5fd65fb2346d1))

## 0.130.0 (2026-09-30)

Full Changelog: [sdk-v0.129.0...sdk-v0.130.0](https://github.com/anthropics/anthropic-sdk-typescript/compare/sdk-v0.129.0...sdk-v0.130.0)

### Features

* **api:** add a refusal stop reason and stop_details to Managed Agents session idle events ([5cd6910](https://github.com/anthropics/anthropic-sdk-typescript/commit/5cd6910a0e74923f1bef35f5368f9c2cee410058))
* **api:** add Claude Enterprise analytics, spend limits, and RBAC groups and roles to the Admin API ([109c766](https://github.com/anthropics/anthropic-sdk-typescript/commit/109c76647ab5c997820e3d316f4df192926e4156))
* **api:** add per-user usage and cost reports to the Admin API analytics ([0a74a28](https://github.com/anthropics/anthropic-sdk-typescript/commit/0a74a2833469e2972d08b866bbfcecb096138f73))
* **api:** add Plugins and Plugin Marketplaces to the Admin API ([40c2160](https://github.com/anthropics/anthropic-sdk-typescript/commit/40c2160271c63605f161c0d0dd8a8aff0fcf81de))
* **api:** add repository error types to Managed Agents session errors ([6735615](https://github.com/anthropics/anthropic-sdk-typescript/commit/673561514091a1339b3350f1beb2ae2ec2528528))
* **api:** allow removing a plugin's org-wide installation setting ([c7d120f](https://github.com/anthropics/anthropic-sdk-typescript/commit/c7d120f29a15b79d3560322836be7b91c5c0b2be))
* **api:** MCP tunnels beta: add read-only `transport` object to Tunnel and return the one-time relay `token` in the create response ([b0e57ce](https://github.com/anthropics/anthropic-sdk-typescript/commit/b0e57ce51410dccafee49103bd1e0d3b307e3504))
* **api:** Organization API endpoints are now GA ([1a1fd8f](https://github.com/anthropics/anthropic-sdk-typescript/commit/1a1fd8f8d7e5b55f4f759150b5c4064da1df45ac))


### Bug Fixes

* **api:** make memory store description, metadata, archived_at required ([ed68900](https://github.com/anthropics/anthropic-sdk-typescript/commit/ed68900ed31097a089afbdf0b681446020b642ce))
* **api:** type admin plugin preference and marketplace fields as enums ([942ae01](https://github.com/anthropics/anthropic-sdk-typescript/commit/942ae01dc1b9fa0c6cad49ed564c4824e36d3e81))
* **pagination:** auto-paging continues past an empty page while next_page is set ([2d75266](https://github.com/anthropics/anthropic-sdk-typescript/commit/2d75266273fcb7908b3ab24a53d3cdcda2b66002))
* **tool-runner:** only send API fields for runnable tools ([#404](https://github.com/anthropics/anthropic-sdk-typescript/issues/404)) ([a62c2a2](https://github.com/anthropics/anthropic-sdk-typescript/commit/a62c2a2d12234be38f620b60526f179b39e5c738))
* **tools:** stop the session tool runner after any idle that ends the turn ([#878](https://github.com/anthropics/anthropic-sdk-typescript/issues/878)) ([cab32f8](https://github.com/anthropics/anthropic-sdk-typescript/commit/cab32f8b2bea8514572f39a557d08b44ee86568c))


### Chores

* **api:** update MCP Tunnels types and descriptions ([394d60c](https://github.com/anthropics/anthropic-sdk-typescript/commit/394d60cf15873544c3b34a609f8a194d0f566182))
* **docs:** remove placeholder enum descriptions ([04f0812](https://github.com/anthropics/anthropic-sdk-typescript/commit/04f0812ca0c7e761fa58bffdfd95b9cf1f24887c))
* **tests:** fixture update ([#381](https://github.com/anthropics/anthropic-sdk-typescript/issues/381)) ([9cfe4d4](https://github.com/anthropics/anthropic-sdk-typescript/commit/9cfe4d42d097ead9c102dee310fbf674642067d3))

## 0.129.0 (2026-09-28)

Full Changelog: [sdk-v0.128.0...sdk-v0.129.0](https://github.com/anthropics/anthropic-sdk-typescript/compare/sdk-v0.128.0...sdk-v0.129.0)

### Features

* **api:** add between_tools thinking type ([ab51075](https://github.com/anthropics/anthropic-sdk-typescript/commit/ab51075609a2d583dffdca24856f4214779d9e7f))
* **api:** add claude-sonnet-5-5 ([4e77366](https://github.com/anthropics/anthropic-sdk-typescript/commit/4e7736625fd23a5607800e8de4aa3c37daa74a07))
* **api:** add ClientToolUnion type for client-executed tools ([2c1d2d7](https://github.com/anthropics/anthropic-sdk-typescript/commit/2c1d2d712071a5f10d2e70ea02dc33425b087799))
* **api:** add include_inherited and source to workspace rate limits ([66e925e](https://github.com/anthropics/anthropic-sdk-typescript/commit/66e925e54ff3435a56f51f687641728b94aff306))
* **api:** add typed event type values to the Managed Agents events list filter ([8ac4a26](https://github.com/anthropics/anthropic-sdk-typescript/commit/8ac4a26809418453b64fee79f8ec790d32d1f92c))
* **api:** cache diagnostics GA — diagnostics on Message / MessageCreateParams ([5ba5f29](https://github.com/anthropics/anthropic-sdk-typescript/commit/5ba5f29696d520f68a794936eff7337dce83ac05))
* **tools:** optionally start tool calls while the reply streams ([083969b](https://github.com/anthropics/anthropic-sdk-typescript/commit/083969beadb360b9c4b329ee2541f67bd78d9caf))


### Bug Fixes

* **client:** also send X-Stainless-Timeout for client-level timeouts ([b84783b](https://github.com/anthropics/anthropic-sdk-typescript/commit/b84783b6ee03eed519d622ea1e477cf8eb3863bf))
* **client:** send upload filenames as given, with no placeholder ([f9d3e98](https://github.com/anthropics/anthropic-sdk-typescript/commit/f9d3e980b1b498c1c452300a205811f6a56de69b))
* **helpers:** degrade between_tools thinking to disabled on fallback hops ([#841](https://github.com/anthropics/anthropic-sdk-typescript/issues/841)) ([edbbf05](https://github.com/anthropics/anthropic-sdk-typescript/commit/edbbf05a62ffe2c95c13810f6d7a0a2796786e5f))
* **internal:** let bundlers drop unused classes with more than ten private-member assignments ([67c7adb](https://github.com/anthropics/anthropic-sdk-typescript/commit/67c7adbe5ebae805631e104b341d932a1554bda8))
* **streaming:** show every complete array item and hold back unfinished numbers in partial tool input ([#781](https://github.com/anthropics/anthropic-sdk-typescript/issues/781)) ([5806588](https://github.com/anthropics/anthropic-sdk-typescript/commit/58065889d6b112db6da5127484e0a24025e3fa37))


### Performance Improvements

* **streaming:** drop the redundant iterSSEChunks layer ([0357f81](https://github.com/anthropics/anthropic-sdk-typescript/commit/0357f812dab273c0780c558606663a03e93e34df))
* **streaming:** take each string token as one slice in the partial JSON tokenizer ([#255](https://github.com/anthropics/anthropic-sdk-typescript/issues/255)) ([cdfb1e5](https://github.com/anthropics/anthropic-sdk-typescript/commit/cdfb1e55afebe1c3be50401ca56bebf0ff009a4e))


### Chores

* **api:** deprecate the betas param on GA models and completions methods ([5c74e45](https://github.com/anthropics/anthropic-sdk-typescript/commit/5c74e4532bb69f22afa3e08013645ac059440aef))
* **api:** list the known model ids first in the Model types ([9452822](https://github.com/anthropics/anthropic-sdk-typescript/commit/94528226386311c3ade468cbdea0326c06a1e53d))
* **ci:** choose the CI runner by repository ([33db1ec](https://github.com/anthropics/anthropic-sdk-typescript/commit/33db1ec2e99a415ff98619cf88ddddbf2b7ca7b1))
* **docs:** clarify that stream: true returns the raw event stream ([4286c22](https://github.com/anthropics/anthropic-sdk-typescript/commit/4286c227c3a605bf04d4f59ffb496f44c102a6ec))
* **docs:** make Managed Agents actor descriptions resource-neutral ([15733f9](https://github.com/anthropics/anthropic-sdk-typescript/commit/15733f98deaae4aee2fba26c1bfe4ee1514c7080))
* **docs:** restore the research-preview notice on the Dream type ([b32f8ba](https://github.com/anthropics/anthropic-sdk-typescript/commit/b32f8baa27c40ad5901531024bae86e0ca046bb5))
* **internal:** move old constants around ([0cd8edf](https://github.com/anthropics/anthropic-sdk-typescript/commit/0cd8edfdc6dd91af4ffee4ed3cc7fc8cc22d65e3))
* **tests:** add diagnostics to the parser test's Message fixtures ([eb5ca58](https://github.com/anthropics/anthropic-sdk-typescript/commit/eb5ca58d51ed3309b1f317b20f7d248b036ba76a))
* **tools:** remove client-side compaction control ([#802](https://github.com/anthropics/anthropic-sdk-typescript/issues/802)) ([9c3e8a5](https://github.com/anthropics/anthropic-sdk-typescript/commit/9c3e8a5ffa38c35dec32f0258becd360babd5fb1))


### Documentation

* **api:** prefer each field's own description over its shared type's ([5193478](https://github.com/anthropics/anthropic-sdk-typescript/commit/51934782720725acca570edeb0a3a7501ca7dbd8))
* expand CLAUDE.md into a full contributor guide ([98d2ddb](https://github.com/anthropics/anthropic-sdk-typescript/commit/98d2ddbce7c1eabbabe5a130d18d307c237fb75c))

## 0.128.0 (2026-09-22)

Full Changelog: [sdk-v0.127.0...sdk-v0.128.0](https://github.com/anthropics/anthropic-sdk-typescript/compare/sdk-v0.127.0...sdk-v0.128.0)

### Features

* **api:** add support for claude-opus-5-5, inline tool definitions and MCP tool-list pinning (beta) ([eff2748](https://github.com/anthropics/anthropic-sdk-typescript/commit/eff27483d20beffef332312ef764a92c80ec5681))


### Bug Fixes

* **api:** share one evaluated_permission enum across Managed Agents events ([0c1cc0f](https://github.com/anthropics/anthropic-sdk-typescript/commit/0c1cc0fdf89efed709728e7f4fc8ac9ce3149cdb))
* **tools:** addTools() takes effect straight away ([#773](https://github.com/anthropics/anthropic-sdk-typescript/issues/773)) ([1ccdad0](https://github.com/anthropics/anthropic-sdk-typescript/commit/1ccdad0d1b6ad76eefd22085e4653e865e453af3))
* **tools:** leave reply-only params off the tool runner's compaction request ([#769](https://github.com/anthropics/anthropic-sdk-typescript/issues/769)) ([8afc336](https://github.com/anthropics/anthropic-sdk-typescript/commit/8afc3364dc739fb32c9ff4dd2802941c518e4147))


### Chores

* **docs:** add descriptions to the Dreams API reference ([ea4ddd1](https://github.com/anthropics/anthropic-sdk-typescript/commit/ea4ddd1ee391f06fc054e67516cb1a631d3b83ec))
* **docs:** add descriptions to the User Profiles API reference ([ea4ddd1](https://github.com/anthropics/anthropic-sdk-typescript/commit/ea4ddd1ee391f06fc054e67516cb1a631d3b83ec))
* **docs:** add memory store descriptions to the Managed Agents API reference ([ea4ddd1](https://github.com/anthropics/anthropic-sdk-typescript/commit/ea4ddd1ee391f06fc054e67516cb1a631d3b83ec))
* **docs:** improve descriptions in the Dreams API reference ([971c54a](https://github.com/anthropics/anthropic-sdk-typescript/commit/971c54a5dd562aa077ffcbe03883d13523c8d0ed))
* **docs:** simplify the session thread agent type description ([ccf71a2](https://github.com/anthropics/anthropic-sdk-typescript/commit/ccf71a27bd5b66dcd6c663afb2193a33e2041108))
* **docs:** update diagnostics field descriptions on beta messages ([c0b8746](https://github.com/anthropics/anthropic-sdk-typescript/commit/c0b87466791e409df068d7c3b7b8aad43997818f))
* **internal:** add property-based tests for partial JSON parsing ([#776](https://github.com/anthropics/anthropic-sdk-typescript/issues/776)) ([3ffac09](https://github.com/anthropics/anthropic-sdk-typescript/commit/3ffac0927f708de329763083b54266947851d4b4))

## 0.127.0 (2026-09-18)

Full Changelog: [sdk-v0.126.0...sdk-v0.127.0](https://github.com/anthropics/anthropic-sdk-typescript/compare/sdk-v0.126.0...sdk-v0.127.0)

### Features

* **api:** add group with display_name to rate limits, deprecate group_type ([2575d97](https://github.com/anthropics/anthropic-sdk-typescript/commit/2575d977be0508d0bd3e3c429b758efeb1e240a2))
* **tools:** add compactBeforeNextTurn() to the tool runner ([#682](https://github.com/anthropics/anthropic-sdk-typescript/issues/682)) ([9f75ca6](https://github.com/anthropics/anthropic-sdk-typescript/commit/9f75ca69905ba808709c95f31c4159e74fbf6e19))


### Bug Fixes

* **BetaMessageStream:** stop coercing a null compaction_delta content into "null" ([#655](https://github.com/anthropics/anthropic-sdk-typescript/issues/655)) ([dbd6845](https://github.com/anthropics/anthropic-sdk-typescript/commit/dbd684543914f57d8d974d28ad97769d123e56a1))
* **client:** don't retry requests whose body is a stream or iterator ([eebc1b9](https://github.com/anthropics/anthropic-sdk-typescript/commit/eebc1b995b031c7e288a03c1621a3834cc71f3e3))
* **client:** join multiple anthropic-beta values with a comma and no space ([#638](https://github.com/anthropics/anthropic-sdk-typescript/issues/638)) ([e0cb1ff](https://github.com/anthropics/anthropic-sdk-typescript/commit/e0cb1ff479dcd26e58e47dc1ba8c9d68d191e6b5))
* **client:** make pagination exports on the client namespace type-only ([5adea1f](https://github.com/anthropics/anthropic-sdk-typescript/commit/5adea1f6fa5063b06fe3384f23d46fb0418da3c4))
* **internal:** drop jest from tsconfig types ([60588af](https://github.com/anthropics/anthropic-sdk-typescript/commit/60588af343e0c19cc507e5eaef62fb86f28c4c38))
* **middleware:** echo a streamed compaction summary in the fallback continuation ([#657](https://github.com/anthropics/anthropic-sdk-typescript/issues/657)) ([2e0f004](https://github.com/anthropics/anthropic-sdk-typescript/commit/2e0f0042e8d39d0dccfac8bdcaa42e3d10de626e))
* **tools:** keep $defs when transformJSONSchema root is a $ref ([#687](https://github.com/anthropics/anthropic-sdk-typescript/issues/687)) ([57a9f30](https://github.com/anthropics/anthropic-sdk-typescript/commit/57a9f30bf3cb166666dc8fa3006384977cca8bf6))


### Performance Improvements

* **client:** skip formatting request details when debug logging is off ([2b29ed2](https://github.com/anthropics/anthropic-sdk-typescript/commit/2b29ed2f71ea72beed40fea45f532f5aec64af2d))


### Chores

* **ci:** publish releases from Node 24 with its bundled npm ([6b3c6f5](https://github.com/anthropics/anthropic-sdk-typescript/commit/6b3c6f544a17d268ca24e56458b391bb3ad13b26))
* **docs:** add descriptions for enum values and path parameters ([cb254c4](https://github.com/anthropics/anthropic-sdk-typescript/commit/cb254c48f3d15edb66b77ff36a3835123ef31fc6))
* **docs:** clarify the compaction tool_changes and tool change descriptions ([5a695eb](https://github.com/anthropics/anthropic-sdk-typescript/commit/5a695eb84e48b7e639465aecd09442ac168f78a5))
* **internal:** build the sub-packages with TypeScript 6.0.3 ([8a69ff5](https://github.com/anthropics/anthropic-sdk-typescript/commit/8a69ff594ffeec3f6bd964030086b01ae5354aaf))
* **internal:** build with TypeScript 6.0.3 and typescript-eslint 8.58.0 ([01f3ee6](https://github.com/anthropics/anthropic-sdk-typescript/commit/01f3ee693619bd099ce2a85c76a565a46885be19))
* **internal:** keep lib/internal out of the published exports map ([763fb43](https://github.com/anthropics/anthropic-sdk-typescript/commit/763fb43ee3a8d55fda55d99fe84a3af4d894366c))
* **internal:** re-export pagination classes with a plain export list ([c77bdc3](https://github.com/anthropics/anthropic-sdk-typescript/commit/c77bdc3ce95e56cfce425fb1fb1edf21caa74de5))
* **internal:** share a single Simplify type util ([31d5e75](https://github.com/anthropics/anthropic-sdk-typescript/commit/31d5e7574613a6be77e9be5b88b2e73eef50dca2))
* **internal:** switch unit tests from jest to vitest ([110542d](https://github.com/anthropics/anthropic-sdk-typescript/commit/110542dde844ce5171807af0b8f6dcd14a89a825), [788c9c6](https://github.com/anthropics/anthropic-sdk-typescript/commit/788c9c62ba2bd8180ffc7dcebd1cee14cd692d03))

## 0.126.0 (2026-09-15)

Full Changelog: [sdk-v0.125.0...sdk-v0.126.0](https://github.com/anthropics/anthropic-sdk-typescript/compare/sdk-v0.125.0...sdk-v0.126.0)

### Features

* **api:** add auto mode tool permissions for Managed Agents ([7829b43](https://github.com/anthropics/anthropic-sdk-typescript/commit/7829b4302375a14db64d5536226768601f843233))
* **api:** add compaction parameter and signed compaction blocks (beta) ([05fd878](https://github.com/anthropics/anthropic-sdk-typescript/commit/05fd87804f1cb2db1ea94528ba3b5087403177ba))
* **api:** add enum types for workspace data-residency geo fields ([89c5920](https://github.com/anthropics/anthropic-sdk-typescript/commit/89c59203ec82987a500f8ab9ddf591d1ee6067ae))
* **api:** add thinking_mismatch_allowed entries to input_transformations (beta) ([1f32871](https://github.com/anthropics/anthropic-sdk-typescript/commit/1f32871253f8791de968bcc72e33cc0acf350811))
* **api:** add url_sources to the web fetch tool ([ee23dd2](https://github.com/anthropics/anthropic-sdk-typescript/commit/ee23dd2b1000499cdbe5dcce1c7487c6744d33d1))
* **api:** add workspace_id parameter to user profiles methods ([f5b9fb7](https://github.com/anthropics/anthropic-sdk-typescript/commit/f5b9fb74ec19e23cd19f6be5120d403a54e05515))


### Bug Fixes

* **api:** mark usage iteration model as nullable ([bec3bec](https://github.com/anthropics/anthropic-sdk-typescript/commit/bec3beca3c3b1111b078b9aaedc9791a7baf6b9e))
* **api:** use one input transformation type for message and delta event ([e016d25](https://github.com/anthropics/anthropic-sdk-typescript/commit/e016d25ee46611fb6e37d856e3c54f234ca04b27))
* **client:** ignore invalid Retry-After values and validate maxRetries ([7829b43](https://github.com/anthropics/anthropic-sdk-typescript/commit/7829b4302375a14db64d5536226768601f843233))
* **client:** retry connection errors in the async client and stop blocking in the coroutine retry loop ([7829b43](https://github.com/anthropics/anthropic-sdk-typescript/commit/7829b4302375a14db64d5536226768601f843233))
* **client:** stop waiting for a retry as soon as the request is aborted ([941aaea](https://github.com/anthropics/anthropic-sdk-typescript/commit/941aaea3ca9a42e00b1979f9eac8ca19ae9eb0dd))
* **client:** use the default backoff when Retry-After is out of range ([1090c44](https://github.com/anthropics/anthropic-sdk-typescript/commit/1090c44d11afa79316f68acd53392cbd1ad071ca))
* **internal:** stop a declaration file using a type that needs TypeScript 5.7 ([e32a956](https://github.com/anthropics/anthropic-sdk-typescript/commit/e32a956ec4fa40189579357dd2a3f090142cde0f))


### Performance Improvements

* add "sideEffects": false so bundlers can drop unused modules ([f804366](https://github.com/anthropics/anthropic-sdk-typescript/commit/f804366911e95fb15a73dc69f918d2ade3adfaf3))
* mark classes as pure so bundlers can drop unused ones ([f804366](https://github.com/anthropics/anthropic-sdk-typescript/commit/f804366911e95fb15a73dc69f918d2ade3adfaf3))


### Chores

* **docs:** clarify that session_thread_id on tool use events is informational ([a07ecf3](https://github.com/anthropics/anthropic-sdk-typescript/commit/a07ecf3e54502cc635c6a5a6ed790d4a2fd70b47))
* **docs:** correct the compaction beta's parameter descriptions ([eb9abd2](https://github.com/anthropics/anthropic-sdk-typescript/commit/eb9abd200de3a13098a796fa8482f2764df6bd98))
* **internal:** move the sub-packages off ts-node and modernise their tsconfig ([1d7cd91](https://github.com/anthropics/anthropic-sdk-typescript/commit/1d7cd915ab581332085f738d1eb5ed17464004d7))
* **internal:** move tsconfig off settings deprecated in TypeScript 6 ([e0d58f6](https://github.com/anthropics/anthropic-sdk-typescript/commit/e0d58f60a4261d5620af2a1496b0d9d5dc2d307c))
* **internal:** pin the pnpm version with an integrity hash ([f804366](https://github.com/anthropics/anthropic-sdk-typescript/commit/f804366911e95fb15a73dc69f918d2ade3adfaf3))
* **internal:** root package drops ts-node; repo root becomes ESM ([3f371a1](https://github.com/anthropics/anthropic-sdk-typescript/commit/3f371a1e11b66938914fbda6ee6d613b008716d1))
* **internal:** stop using ts-node for the publish script and the ecosystem test runner ([2e589c8](https://github.com/anthropics/anthropic-sdk-typescript/commit/2e589c87fe7f151960699112bd2b42de1c198f9a))
* **tests:** stop the mock server without failing a passing test run ([a364c12](https://github.com/anthropics/anthropic-sdk-typescript/commit/a364c123e19a19b343fb3a028d39d26065433929))


### Documentation

* **api:** clarify usage.iterations entry typing under server-side fallback ([c5f0ef3](https://github.com/anthropics/anthropic-sdk-typescript/commit/c5f0ef36fda2996081a9f9b6b931a07289199677))
* **api:** compaction instructions replace the server's summarization prompt ([941aaea](https://github.com/anthropics/anthropic-sdk-typescript/commit/941aaea3ca9a42e00b1979f9eac8ca19ae9eb0dd))
* **api:** fix typo in temperature deprecation message ([4a8b49b](https://github.com/anthropics/anthropic-sdk-typescript/commit/4a8b49be58c8c13d90c2cf63baeb38b0a9427c18))
* stop documenting unions with their first variant's description ([fa06caf](https://github.com/anthropics/anthropic-sdk-typescript/commit/fa06caf394f7683aaf0fdb1335276b75688798b4))

## 0.125.0 (2026-09-10)

Full Changelog: [sdk-v0.124.0...sdk-v0.125.0](https://github.com/anthropics/anthropic-sdk-typescript/compare/sdk-v0.124.0...sdk-v0.125.0)

### Features

* **api:** add auto mode tool permissions for Managed Agents ([7f5e2c6](https://github.com/anthropics/anthropic-sdk-typescript/commit/7f5e2c6d01eb3498b86ddbf5eaf1327c266f2ded))
* **api:** add content_too_large web_fetch tool error code ([f06416e](https://github.com/anthropics/anthropic-sdk-typescript/commit/f06416ebff8d2857d8ca9d06123ef6a9cedf2c94))
* **api:** add the user-profiles-2026-09-04 beta value and external_user_details to user profiles ([318d42d](https://github.com/anthropics/anthropic-sdk-typescript/commit/318d42daeb7bbba4eefce7590c3db0bb1dd81b5d))
* **api:** support mounting public GitHub repositories without an authorization_token in Managed Agents sessions ([9e2d945](https://github.com/anthropics/anthropic-sdk-typescript/commit/9e2d945226435360915908c529ba7c6969f64458))


### Chores

* **client:** clean up the unused idempotency request option ([4ce2772](https://github.com/anthropics/anthropic-sdk-typescript/commit/4ce2772a5020e252725f21400d211b762eb76cdc))
* **docs:** correct the environment scope field description ([835c677](https://github.com/anthropics/anthropic-sdk-typescript/commit/835c67764a183cd7d2862b0689a5cce1f4416879))
* **internal:** restore package version ([b43a7f6](https://github.com/anthropics/anthropic-sdk-typescript/commit/b43a7f68a067206757391d83a4f7e87e742ef9a1))
* **internal:** stop stamping the package version into generated files ([80ace5e](https://github.com/anthropics/anthropic-sdk-typescript/commit/80ace5ec7737ed08acfccfa7becaa62c0043b90a))
* **tests:** restore empty test package marker files ([4f27519](https://github.com/anthropics/anthropic-sdk-typescript/commit/4f2751917c04ce1fcd229244f5949acfad804ccd))

## 0.124.0 (2026-09-04)

Full Changelog: [sdk-v0.123.0...sdk-v0.124.0](https://github.com/anthropics/anthropic-sdk-typescript/compare/sdk-v0.123.0...sdk-v0.124.0)

### Features

* **api:** add Claude Tag category and user breakdowns to usage reports ([669ff22](https://github.com/anthropics/anthropic-sdk-typescript/commit/669ff2243179acb2df775e62bfd75e3da1d60d81))
* **api:** add named types for organization compliance settings state ([54be8da](https://github.com/anthropics/anthropic-sdk-typescript/commit/54be8da7176d7aaa2c3e62ad2e0d5289182a55ed))
* **api:** add support for sending a workspace ID on more endpoints ([a11e6f1](https://github.com/anthropics/anthropic-sdk-typescript/commit/a11e6f1d3bb0e12e6369d3611a232a6234e715eb))


### Bug Fixes

* repair custom-code merge in messages resources ([#455](https://github.com/anthropics/anthropic-sdk-typescript/issues/455)) ([7ac43b9](https://github.com/anthropics/anthropic-sdk-typescript/commit/7ac43b92e793f06626bfa7d22ad152e2f44c4d3c))
* **tools:** create agent-toolset files and directories owner-only ([#485](https://github.com/anthropics/anthropic-sdk-typescript/issues/485)) ([a9c2298](https://github.com/anthropics/anthropic-sdk-typescript/commit/a9c2298873db41b5084efaac01683b025ca2a4f6))


### Chores

* **internal:** bundle the mock server spec and update breaking-change detection ([8752d02](https://github.com/anthropics/anthropic-sdk-typescript/commit/8752d0242274ddec2228fdb6d99a0c5a8885e6d7))
* **internal:** codegen related update ([a63afbc](https://github.com/anthropics/anthropic-sdk-typescript/commit/a63afbc47d527d449ab7ae2a68ae49c05cb8e6df))
* **tests:** reword the skip reason on the path-level query param tests ([999bee5](https://github.com/anthropics/anthropic-sdk-typescript/commit/999bee5bb813bf3857cfada85a6ec89cfb2daa26))


### Documentation

* **api:** update a few doc strings ([2ef3d59](https://github.com/anthropics/anthropic-sdk-typescript/commit/2ef3d59b81d59d9b12468650a4151b61d8535387))

## 0.123.0 (2026-09-01)

Full Changelog: [sdk-v0.122.0...sdk-v0.123.0](https://github.com/anthropics/anthropic-sdk-typescript/compare/sdk-v0.122.0...sdk-v0.123.0)

### Features

* **api:** beta user profiles: add external_user_onboarded_at, remove relationship in favor of access_type ([3efb1a1](https://github.com/anthropics/anthropic-sdk-typescript/commit/3efb1a1a812e30db1da695a1a16cce50cc950cfc))
* **api:** manual updates ([c6f0bda](https://github.com/anthropics/anthropic-sdk-typescript/commit/c6f0bdaff67aa65dfcb6a6e02b83e60f1de50ec7))
* **api:** organization compliance settings, user-profile order_by, memory-store and toolset schema updates ([8e2f0c2](https://github.com/anthropics/anthropic-sdk-typescript/commit/8e2f0c2f7ec7edf861e40d3131939fb819113e95))


### Bug Fixes

* keep credential file access out of non-Node bundles ([ab6a4b2](https://github.com/anthropics/anthropic-sdk-typescript/commit/ab6a4b2814f09d20da12fa8ce3592d91ef2b2f89))


### Chores

* **internal:** codegen related update ([788ea8b](https://github.com/anthropics/anthropic-sdk-typescript/commit/788ea8bdaa1077c472041f5424e7250fefb71564))


### Documentation

* **changelog:** detail the beta files/skills GA-shape change ([#1175](https://github.com/anthropics/anthropic-sdk-typescript/issues/1175)) ([4951de0](https://github.com/anthropics/anthropic-sdk-typescript/commit/4951de02e8322ca353592a1546f78047a7633c4a))

## 0.122.0 (2026-08-27)

Full Changelog: [sdk-v0.121.0...sdk-v0.122.0](https://github.com/anthropics/anthropic-sdk-typescript/compare/sdk-v0.121.0...sdk-v0.122.0)

### Features

* **api:** beta files/skills namespaces use GA shapes; drop dated beta header pins ([45d693a](https://github.com/anthropics/anthropic-sdk-typescript/commit/45d693a66bc7fb1af66d9c4e3625f6d6f64bae59))

  The beta Files and Skills namespaces (`client.beta.files`, `client.beta.skills`) no longer send the `files-api-2025-04-14` / `skills-2025-10-02` headers and return the same shapes as `client.files` / `client.skills` (with `Beta`-prefixed type names). Requests that still send those headers on raw HTTP keep receiving the beta shapes.

  Changes in the beta namespaces:
  - `client.beta.skills.delete()` now deletes a Skill together with all of its versions (previously refused while any version existed). It returns `BetaDeletedSkill` (was `SkillDeleteResponse`).
  - Beta Messages type `BetaSkill` (the `{type, skill_id, version}` entry in `BetaContainer.skills`) is renamed `BetaContainerSkill`; the request-side `BetaSkillParams` keeps its name. `BetaSkill` now names the Skill object returned by `client.beta.skills.create()` / `retrieve()` / `list()` (replacing `SkillCreateResponse` / `SkillRetrieveResponse` / `SkillListResponse`), and skill versions are `BetaSkillVersion` / `BetaDeletedSkillVersion` (replacing `Version*Response`).
  - `client.beta.files.list()` returns a `BetaFileMetadataPageCursor` (`PageCursor<BetaFileMetadata>` with `data` / `next_page`) and `FileListParams` paginates with `page` / `ids` (was `BetaFileMetadataPage`, a `Page<BetaFileMetadata>` with `data`, `has_more`, `first_id`, `last_id` and `before_id` / `after_id`); `for await` auto-pagination is unchanged. `BetaSkill` uses `display_name` (was `display_title`, also in `SkillCreateParams`) and `latest_version_id` (was `latest_version`), and `BetaSkillVersion` is addressed by its `skver_…` `id` (the Unix-timestamp `version` field is gone).

  Migration guides: [Migrate from `files-api-2025-04-14`](https://platform.claude.com/docs/en/build-with-claude/files#migrate-from-files-api-2025-04-14) · [Migrate from `skills-2025-10-02`](https://platform.claude.com/docs/en/build-with-claude/skills-guide#migrate-from-skills-2025-10-02)


### Bug Fixes

* **client:** classify cross-realm DOMException abort/timeout errors correctly ([1bd6395](https://github.com/anthropics/anthropic-sdk-typescript/commit/1bd639515e9948c1dc45047ce5cb4fcfc5c436b8))
* **client:** use configured logger for SSE parse errors ([80eeaf7](https://github.com/anthropics/anthropic-sdk-typescript/commit/80eeaf7b01b49ed83abd38bb6841b4ad25b06fe6))
* **sessions:** make event accumulator forward-compatible with new event types ([#410](https://github.com/anthropics/anthropic-sdk-typescript/issues/410)) ([2d084fd](https://github.com/anthropics/anthropic-sdk-typescript/commit/2d084fdaeb6b51a1613f321cd65e2184d55d8d1e))
* **tools:** let read return a view_range of a file over the size cap ([#427](https://github.com/anthropics/anthropic-sdk-typescript/issues/427)) ([56b3260](https://github.com/anthropics/anthropic-sdk-typescript/commit/56b32601f6b97a0d56450f2eba19e58d1bb0202e))
* **uploads:** default bare Blob filename on skills endpoints ([#422](https://github.com/anthropics/anthropic-sdk-typescript/issues/422)) ([e111649](https://github.com/anthropics/anthropic-sdk-typescript/commit/e1116491dd4021d0237d1bb440237677a03045f5))
* **webhooks:** require headers to be passed to `unwrap()` ([3230804](https://github.com/anthropics/anthropic-sdk-typescript/commit/3230804e63371f535a850d1df6752284643a01fe))


### Chores

* **internal:** codegen related update ([c2f327a](https://github.com/anthropics/anthropic-sdk-typescript/commit/c2f327a30d14a4b1ee4cc777a4d0b37f5d44f0af))


### Documentation

* **api:** clarify pagination on the organization rate-limit list endpoints ([d6015b9](https://github.com/anthropics/anthropic-sdk-typescript/commit/d6015b90b3e895cd173b7d71038ec71bf467a69b))
* document TypeScript 5.0 as the minimum supported version ([788e721](https://github.com/anthropics/anthropic-sdk-typescript/commit/788e7217937471e07af3800ab65172eafbf32e2a))

## 0.121.0 (2026-08-26)

Full Changelog: [sdk-v0.120.0...sdk-v0.121.0](https://github.com/anthropics/anthropic-sdk-typescript/compare/sdk-v0.120.0...sdk-v0.121.0)

### Features

* **api:** add `updates` thinking display mode (beta) ([22274ea](https://github.com/anthropics/anthropic-sdk-typescript/commit/22274eaf968edc62a8b9e1f39a1913f5e04b2ada))
* **api:** add missing anthropic-beta values ([0779f02](https://github.com/anthropics/anthropic-sdk-typescript/commit/0779f02666cfc6088c1555ee25e8cd8677e421da))
* **api:** add support for Organization API endpoints ([8b61e7a](https://github.com/anthropics/anthropic-sdk-typescript/commit/8b61e7a4d441d662cd121c94c6d27dbffa5c294a))
* **helpers:** support Standard Schema for structured outputs and tools ([7880078](https://github.com/anthropics/anthropic-sdk-typescript/commit/788007889c048e18f6bdf19d4903f1ac96f66cb0))


### Bug Fixes

* **tools:** keep the tool runner going on pause_turn ([#288](https://github.com/anthropics/anthropic-sdk-typescript/issues/288)) ([f040dc9](https://github.com/anthropics/anthropic-sdk-typescript/commit/f040dc9d39a3ec471a87ac8eb93387fb7d9960c3))
* **types:** don't reference NodeJS.ProcessEnv from published types ([#367](https://github.com/anthropics/anthropic-sdk-typescript/issues/367)) ([fd38dfd](https://github.com/anthropics/anthropic-sdk-typescript/commit/fd38dfdc48beec5d0d3640b65ac3e467bc73ea4e))


### Chores

* **docs:** clarify skill version `latest` support and memory version retention ([7405a69](https://github.com/anthropics/anthropic-sdk-typescript/commit/7405a692be3ab6728037223482337f640cfa00b9))
* **examples:** remove redundant main().catch boilerplate ([154ace7](https://github.com/anthropics/anthropic-sdk-typescript/commit/154ace7ea8ccd66d59b3a7d2ca61dcff82b39417))
* **internal:** cancel superseded CI runs ([0532c98](https://github.com/anthropics/anthropic-sdk-typescript/commit/0532c9878433dd93cc1b7b34c8a895f2a80aeb2c))
* **internal:** codegen related update ([228ff1e](https://github.com/anthropics/anthropic-sdk-typescript/commit/228ff1e5fa09fe6d6e1cca2cb876d2fa29d431b6))
* **internal:** minor workflow reformat ([41b6c31](https://github.com/anthropics/anthropic-sdk-typescript/commit/41b6c3190f4c4196817e9102fac1f9fca674452e))
* **internal:** tighten publint and attw lint checks ([e3fbd62](https://github.com/anthropics/anthropic-sdk-typescript/commit/e3fbd62677554699b51498179fe15feb73f1f24e))


### Documentation

* **api:** clarify session thread agent and usage.iterations compaction descriptions (beta) ([6e852a7](https://github.com/anthropics/anthropic-sdk-typescript/commit/6e852a70ee5db1d514e9459ac627324bfe6c904f))
* **examples:** use adaptive thinking in thinking examples ([3dd7699](https://github.com/anthropics/anthropic-sdk-typescript/commit/3dd7699110fd34b82b795841e76ac40122a63c7d))

## 0.120.0 (2026-08-19)

Full Changelog: [sdk-v0.119.0...sdk-v0.120.0](https://github.com/anthropics/anthropic-sdk-typescript/compare/sdk-v0.119.0...sdk-v0.120.0)

### Features

* **api:** managed agents web search config and self hosted sandbox memory ([ba8ec50](https://github.com/anthropics/anthropic-sdk-typescript/commit/ba8ec50ffe31e10781971a942d54289439307424))


### Chores

* **internal:** use a single pnpm workspace lockfile ([#359](https://github.com/anthropics/anthropic-sdk-typescript/issues/359)) ([3c32145](https://github.com/anthropics/anthropic-sdk-typescript/commit/3c32145d2bc4d53888c6c6857c9af216eec95fb9))

## 0.119.0 (2026-08-19)

Full Changelog: [sdk-v0.118.0...sdk-v0.119.0](https://github.com/anthropics/anthropic-sdk-typescript/compare/sdk-v0.118.0...sdk-v0.119.0)

### Features

* **api:** Files and Skills APIs are now GA; add computer use and browser use toolsets ([ab41aa3](https://github.com/anthropics/anthropic-sdk-typescript/commit/ab41aa32b92a7964b35beb42a6be5b0bec1dd735))

## 0.118.0 (2026-08-18)

Full Changelog: [sdk-v0.117.1...sdk-v0.118.0](https://github.com/anthropics/anthropic-sdk-typescript/compare/sdk-v0.117.1...sdk-v0.118.0)

### Features

* **api:** additions to files and memory stores ([fdc0379](https://github.com/anthropics/anthropic-sdk-typescript/commit/fdc03790dc3e7fb0352298382f8a9603e92e19c2))
* **api:** updates to skill, files, and user profiles ([671e6b1](https://github.com/anthropics/anthropic-sdk-typescript/commit/671e6b187f475b5a7a797adbbe5b908bd74d3935))
* **client:** add helpers for accessing the workspace ID in response headers ([28aa5af](https://github.com/anthropics/anthropic-sdk-typescript/commit/28aa5afe3284bcdc2cc35264f6f4d8dd762e186f))


### Bug Fixes

* **api:** remove unsupported mid_conv_system content block ([ae6ca94](https://github.com/anthropics/anthropic-sdk-typescript/commit/ae6ca9403125b5a0effb22c9d9c65804a99a80bd))
* **session-runner:** retry tool-result sends for at least the lease TTL ([#339](https://github.com/anthropics/anthropic-sdk-typescript/issues/339)) ([7dc6325](https://github.com/anthropics/anthropic-sdk-typescript/commit/7dc632557bfea8475aab8345e27469f02faa6a5a))


### Chores

* **internal:** bump zod to 4.4.3 ([#334](https://github.com/anthropics/anthropic-sdk-typescript/issues/334)) ([faa5b7b](https://github.com/anthropics/anthropic-sdk-typescript/commit/faa5b7b841a31967ee4679423c22802d4e70c79f))
* **internal:** remove leftover prism references ([a163b96](https://github.com/anthropics/anthropic-sdk-typescript/commit/a163b960ce982ffb2827a0e95a5ae05a1120aa51))
* stop shipping the v0.50 migration guide and migrate CLI ([53992d7](https://github.com/anthropics/anthropic-sdk-typescript/commit/53992d708ba024c25adabc864fe0268cc065865d))


### Documentation

* **tools:** warn that blocking tool bodies stall the worker heartbeat ([#299](https://github.com/anthropics/anthropic-sdk-typescript/issues/299)) ([908fdb5](https://github.com/anthropics/anthropic-sdk-typescript/commit/908fdb5d9de8809190bdcf9d14a8319e80d8f31c))

## 0.117.1 (2026-08-13)

Full Changelog: [sdk-v0.117.0...sdk-v0.117.1](https://github.com/anthropics/anthropic-sdk-typescript/compare/sdk-v0.117.0...sdk-v0.117.1)

### Chores

* **ci:** allow manually re-publishing a package to npm from the release workflow ([af60c1f](https://github.com/anthropics/anthropic-sdk-typescript/commit/af60c1f980557368fb10c3701d8dc8a1fa75d70e))
* **internal:** tag uploaded preview builds with the branch name ([#295](https://github.com/anthropics/anthropic-sdk-typescript/issues/295)) ([228f44e](https://github.com/anthropics/anthropic-sdk-typescript/commit/228f44ee4848e6a26be27d26093635e2dba783ea))

## 0.117.0 (2026-08-13)

Full Changelog: [sdk-v0.116.0...sdk-v0.117.0](https://github.com/anthropics/anthropic-sdk-typescript/compare/sdk-v0.116.0...sdk-v0.117.0)

### Features

* **api:** add output_behavior to dream creation (create a new memory store or update the input store in place) ([6a5bd0f](https://github.com/anthropics/anthropic-sdk-typescript/commit/6a5bd0f34d214759f97d485e46b09203fff3ea99))


### Bug Fixes

* **build:** include dotfiles when flattening dist during git installs ([917dbbb](https://github.com/anthropics/anthropic-sdk-typescript/commit/917dbbb40070dbd1f861b16fcf297720d96f691b))
* **client:** add models ([a7bfbb1](https://github.com/anthropics/anthropic-sdk-typescript/commit/a7bfbb1b31e9d1dffe9a83b90ec1d0dabf5c36db))
* **messages:** honor per-request timeout in the non-streaming long-request check ([#272](https://github.com/anthropics/anthropic-sdk-typescript/issues/272)) ([0fdd8a8](https://github.com/anthropics/anthropic-sdk-typescript/commit/0fdd8a8feb5d16fbb943490a2b1e8ecf915596d6))
* **streaming:** apply all message_delta fields when accumulating streamed messages ([#289](https://github.com/anthropics/anthropic-sdk-typescript/issues/289)) ([7b82659](https://github.com/anthropics/anthropic-sdk-typescript/commit/7b82659d70201ae3edab846f1693366db7e62ce3))
* **tool-runner:** forward the response container id to the next request ([#271](https://github.com/anthropics/anthropic-sdk-typescript/issues/271)) ([5bdee4a](https://github.com/anthropics/anthropic-sdk-typescript/commit/5bdee4a8ddd83e2f1c71daa429345b3b0fea4602))
* **tools:** align path resolution, skill-archive members, and heartbeat bounds with the other SDKs ([#264](https://github.com/anthropics/anthropic-sdk-typescript/issues/264)) ([5fbc729](https://github.com/anthropics/anthropic-sdk-typescript/commit/5fbc729c82ec3967c9f76428d0f733b5fa61ddd5))


### Chores

* **ci:** run breaking-change detection as a ci.yml job on every push ([c34c1d5](https://github.com/anthropics/anthropic-sdk-typescript/commit/c34c1d53f3227b3978621590e67f5a33f5cad107))
* **internal:** switch from yarn to pnpm ([f4eeea0](https://github.com/anthropics/anthropic-sdk-typescript/commit/f4eeea09648620d35517513814ffdc3bd3080801))
* **tools:** escape backslashes in skill archive exclusion patterns ([#311](https://github.com/anthropics/anthropic-sdk-typescript/issues/311)) ([67ede1c](https://github.com/anthropics/anthropic-sdk-typescript/commit/67ede1c665883b7785af3240c749601d7ca19255))


### Documentation

* **api:** clarify that user profile name is optional for resold profiles ([1b6fed5](https://github.com/anthropics/anthropic-sdk-typescript/commit/1b6fed5868bd16dd92120440d373da22084be237))

## 0.116.0 (2026-08-07)

Full Changelog: [sdk-v0.115.0...sdk-v0.116.0](https://github.com/anthropics/anthropic-sdk-typescript/compare/sdk-v0.115.0...sdk-v0.116.0)

### Features

* **api:** add `mid-conversation-tool-changes-2026-07-01` beta ([70e04f6](https://github.com/anthropics/anthropic-sdk-typescript/commit/70e04f689baa233e7cb2fed6bb807562f5595928))
* **api:** add support for session budgets, advisor tool, pinned inference location and skills auto-loading from GitHub ([1336a4a](https://github.com/anthropics/anthropic-sdk-typescript/commit/1336a4a90387a7005f6211b6df5e2b247f4cb6b3))
* **tools:** make bash timeout and abort errors matchable by class ([#259](https://github.com/anthropics/anthropic-sdk-typescript/issues/259)) ([201b12e](https://github.com/anthropics/anthropic-sdk-typescript/commit/201b12e8acd69d7ab7068fe078f7988ab23897d2))


### Bug Fixes

* **client:** use hardcoded User-Agent strings instead of constructor names ([0b97f04](https://github.com/anthropics/anthropic-sdk-typescript/commit/0b97f04042584d234162a7ff8a5c4b8095ad800e))


### Chores

* **api:** remove retired Claude Opus 4.1 models ([11b685c](https://github.com/anthropics/anthropic-sdk-typescript/commit/11b685c66fea6d7d8a8e5354af9a188ee6b8c598))
* **docs:** small updates to descriptions ([413cc5f](https://github.com/anthropics/anthropic-sdk-typescript/commit/413cc5f120a1b1879d467ccd7d5edef5b8b1741e))
* **docs:** updates to a few documentation strings ([c38a1de](https://github.com/anthropics/anthropic-sdk-typescript/commit/c38a1de5fc86e9bc59eafdba4adf267398534f6f))
* **internal/deps:** bump @babel/core and @babel/helpers to 7.29.7 ([#261](https://github.com/anthropics/anthropic-sdk-typescript/issues/261)) ([3164934](https://github.com/anthropics/anthropic-sdk-typescript/commit/316493468067bc40a9c00fbf8c7de29c770c4c61))
* **internal/deps:** install tsc-multi from the npm registry ([#265](https://github.com/anthropics/anthropic-sdk-typescript/issues/265)) ([c787f90](https://github.com/anthropics/anthropic-sdk-typescript/commit/c787f9022cf7ba0703bf7399dcb63e491615d2e8))
* **internal:** codegen related update ([73b3d61](https://github.com/anthropics/anthropic-sdk-typescript/commit/73b3d61009118740b0931b537ce03b212c62ab05))

## 0.115.0 (2026-07-24)

Full Changelog: [sdk-v0.114.0...sdk-v0.115.0](https://github.com/anthropics/anthropic-sdk-typescript/compare/sdk-v0.114.0...sdk-v0.115.0)

### Features

* **api:** add claude-opus-5 model ([cdd3606](https://github.com/anthropics/anthropic-sdk-typescript/commit/cdd3606e92745b8a6af07819469cf5dc0636edb2))
* **api:** add tool addition/removal blocks and tool_change events ([cdd3606](https://github.com/anthropics/anthropic-sdk-typescript/commit/cdd3606e92745b8a6af07819469cf5dc0636edb2))
* **api:** expand client-side fallback credit token types and add server-side fallbacks default option ([cdd3606](https://github.com/anthropics/anthropic-sdk-typescript/commit/cdd3606e92745b8a6af07819469cf5dc0636edb2))


### Bug Fixes

* **client:** release abort listeners when requests settle ([#1129](https://github.com/anthropics/anthropic-sdk-typescript/issues/1129)) ([b85e902](https://github.com/anthropics/anthropic-sdk-typescript/commit/b85e902669c78a8293b5390e93e57dd2e3f6c545))

## 0.114.0 (2026-07-23)

Full Changelog: [sdk-v0.113.0...sdk-v0.114.0](https://github.com/anthropics/anthropic-sdk-typescript/compare/sdk-v0.113.0...sdk-v0.114.0)

### Features

* **api:** add new stop reason 'model_context_window_exceeded' ([1ec71c1](https://github.com/anthropics/anthropic-sdk-typescript/commit/1ec71c165d9737cb317e3f8fed818f7a1b8169ad))

## 0.113.0 (2026-07-22)

Full Changelog: [sdk-v0.112.5...sdk-v0.113.0](https://github.com/anthropics/anthropic-sdk-typescript/compare/sdk-v0.112.5...sdk-v0.113.0)

### Features

* **api:** add support for Managed Agents model effort, initial session events, and threads delta streaming ([83fef1e](https://github.com/anthropics/anthropic-sdk-typescript/commit/83fef1e5a65f020750b1f90c46d748a415b6f075))

## 0.112.5 (2026-07-21)

Full Changelog: [sdk-v0.112.4...sdk-v0.112.5](https://github.com/anthropics/anthropic-sdk-typescript/compare/sdk-v0.112.4...sdk-v0.112.5)

### Chores

* **api:** add support for new refusal category ([479efe8](https://github.com/anthropics/anthropic-sdk-typescript/commit/479efe8ade0078966e28d754fa3085c75b6d2a58))
* **internal:** codegen related update ([830fb74](https://github.com/anthropics/anthropic-sdk-typescript/commit/830fb7467c3cc947e31b5d83a2a31d34fc8ebac2))

## 0.112.4 (2026-07-20)

Full Changelog: [sdk-v0.112.3...sdk-v0.112.4](https://github.com/anthropics/anthropic-sdk-typescript/compare/sdk-v0.112.3...sdk-v0.112.4)

### Bug Fixes

* **aws:** preserve AWS options and auth mode across withOptions() ([#214](https://github.com/anthropics/anthropic-sdk-typescript/issues/214)) ([3f7665c](https://github.com/anthropics/anthropic-sdk-typescript/commit/3f7665c5419eb80c489546a70da799648e7d5ff2))


### Chores

* **docs:** small updates ([97f68a8](https://github.com/anthropics/anthropic-sdk-typescript/commit/97f68a88e13ba11b1e903d2d7181da3e4edd5c10))

## 0.112.3 (2026-07-17)

Full Changelog: [sdk-v0.112.2...sdk-v0.112.3](https://github.com/anthropics/anthropic-sdk-typescript/compare/sdk-v0.112.2...sdk-v0.112.3)

### Chores

* **docs:** small updates ([79fd6c7](https://github.com/anthropics/anthropic-sdk-typescript/commit/79fd6c7dd046e066965aa7ab9897695c174f88bb))

## 0.112.2 (2026-07-17)

Full Changelog: [sdk-v0.112.1...sdk-v0.112.2](https://github.com/anthropics/anthropic-sdk-typescript/compare/sdk-v0.112.1...sdk-v0.112.2)

### Chores

* **client:** docs updates ([fdb3a65](https://github.com/anthropics/anthropic-sdk-typescript/commit/fdb3a65501a809b4e949131f2097dc0d84e01cc7))

## 0.112.1 (2026-07-16)

Full Changelog: [sdk-v0.112.0...sdk-v0.112.1](https://github.com/anthropics/anthropic-sdk-typescript/compare/sdk-v0.112.0...sdk-v0.112.1)

## 0.112.0 (2026-07-16)

Full Changelog: [sdk-v0.111.0...sdk-v0.112.0](https://github.com/anthropics/anthropic-sdk-typescript/compare/sdk-v0.111.0...sdk-v0.112.0)

### Features

* **api:** add support for MCP Tunnels ([597ac41](https://github.com/anthropics/anthropic-sdk-typescript/commit/597ac4181f318e46fb974e716467648587e95362))

## 0.111.0 (2026-07-10)

Full Changelog: [sdk-v0.110.0...sdk-v0.111.0](https://github.com/anthropics/anthropic-sdk-typescript/compare/sdk-v0.110.0...sdk-v0.111.0)

### Features

* **api:** add support for dreaming ([77b28a6](https://github.com/anthropics/anthropic-sdk-typescript/commit/77b28a647239fd66d3a31b04fca4a58ebc86e493))
* **tools:** gate session tool calls on evaluated_permission; bound idle by server stop_reason ([68a6d7b](https://github.com/anthropics/anthropic-sdk-typescript/commit/68a6d7b92aaea4d3eaf3a7567db18e3bf6d695ef))


### Chores

* **docs:** small updates to field descriptions ([e25b885](https://github.com/anthropics/anthropic-sdk-typescript/commit/e25b885eacbf26332e6133abff2ea7d72fef2b30))
* **docs:** update model example ([a33f3f0](https://github.com/anthropics/anthropic-sdk-typescript/commit/a33f3f0b7cee244f2dc894900e9fa07cf686228b))
* **docs:** updates to descriptions and examples ([eac4bac](https://github.com/anthropics/anthropic-sdk-typescript/commit/eac4bace325ae901465edf7a503183f669c3c2d8))

## 0.110.0 (2026-07-02)

Full Changelog: [sdk-v0.109.1...sdk-v0.110.0](https://github.com/anthropics/anthropic-sdk-typescript/compare/sdk-v0.109.1...sdk-v0.110.0)

### Features

* **api:** add agent-memory-2026-07-22 beta header ([a470e10](https://github.com/anthropics/anthropic-sdk-typescript/commit/a470e10aaad12078e3e5f2bb9adf6c2652ea9ca0))

## 0.109.1 (2026-07-01)

Full Changelog: [sdk-v0.109.0...sdk-v0.109.1](https://github.com/anthropics/anthropic-sdk-typescript/compare/sdk-v0.109.0...sdk-v0.109.1)

### Chores

* **api:** remove some nonfunctional types from the SDKs ([cc4dd4e](https://github.com/anthropics/anthropic-sdk-typescript/commit/cc4dd4e257cc3354f14e263b0d2441ddae71759e))

## 0.109.0 (2026-06-30)

Full Changelog: [sdk-v0.108.0...sdk-v0.109.0](https://github.com/anthropics/anthropic-sdk-typescript/compare/sdk-v0.108.0...sdk-v0.109.0)

### Features

* **api:** add support for Managed Agents event delta streaming, agent overrides, reverse pagination, vault credential injection scoping, and agent and deployment webhook events ([7f3211b](https://github.com/anthropics/anthropic-sdk-typescript/commit/7f3211b4886053d25e98b91edc90fedc199ef186))

## 0.108.0 (2026-06-30)

Full Changelog: [sdk-v0.107.0...sdk-v0.108.0](https://github.com/anthropics/anthropic-sdk-typescript/compare/sdk-v0.107.0...sdk-v0.108.0)

### Features

* **api:** add support for claude-sonnet-5 ([4588db0](https://github.com/anthropics/anthropic-sdk-typescript/commit/4588db01eccd7529a5d2e99b8e5da3af1acdbbc8))


### Bug Fixes

* **agent-toolset:** allow absolute paths that resolve inside workdir ([#112](https://github.com/anthropics/anthropic-sdk-typescript/issues/112)) ([e951fb2](https://github.com/anthropics/anthropic-sdk-typescript/commit/e951fb2ed70f8d6cd0113ae1642a795404e1cc9a))


### Chores

* format README.md ([#176](https://github.com/anthropics/anthropic-sdk-typescript/issues/176)) ([98dcff7](https://github.com/anthropics/anthropic-sdk-typescript/commit/98dcff71b632a92e0e1dff19ca4a95439a5fe447))

## 0.107.0 (2026-06-29)

Full Changelog: [sdk-v0.106.0...sdk-v0.107.0](https://github.com/anthropics/anthropic-sdk-typescript/compare/sdk-v0.106.0...sdk-v0.107.0)

### Features

* **api:** add support for 20260318 web fetch and support tools ([d7057ea](https://github.com/anthropics/anthropic-sdk-typescript/commit/d7057ea73ba564d1e89cff40c58a85d9375ccbbf))


### Bug Fixes

* **agent-toolset:** bound canonicalize symlink hops; resolve glob matches before confinement check ([#142](https://github.com/anthropics/anthropic-sdk-typescript/issues/142)) ([277be80](https://github.com/anthropics/anthropic-sdk-typescript/commit/277be80af68eb088e954c0008dc1aa932375afe2))
* **types:** restore BatchCreateParams.Request.params dropped by codegen merge ([#165](https://github.com/anthropics/anthropic-sdk-typescript/issues/165)) ([c6b68d2](https://github.com/anthropics/anthropic-sdk-typescript/commit/c6b68d248e037617017fc00f928dbeb9091f917d))


### Chores

* **api:** accept user profile ID's when counting tokens ([6cda67e](https://github.com/anthropics/anthropic-sdk-typescript/commit/6cda67e3b9d97505aa24e318cd22e28837760025))
* **docs:** updates to descriptions and example values ([51a5f81](https://github.com/anthropics/anthropic-sdk-typescript/commit/51a5f8138f8e771a84456628ec9d31b6257d2f3f))


### Documentation

* update readme requirements to match anthropic docs ([#146](https://github.com/anthropics/anthropic-sdk-typescript/issues/146)) ([3818412](https://github.com/anthropics/anthropic-sdk-typescript/commit/3818412d371372fa1054b34a7293853fb3bfbef3))

## 0.106.0 (2026-06-24)

Full Changelog: [sdk-v0.105.0...sdk-v0.106.0](https://github.com/anthropics/anthropic-sdk-typescript/compare/sdk-v0.105.0...sdk-v0.106.0)

### Features

* **client:** add support for system.message streaming events ([a7c14b7](https://github.com/anthropics/anthropic-sdk-typescript/commit/a7c14b7ffc8295e34d8c159d1374f170d2b87767))


### Bug Fixes

* **helpers:** single source for x-stainless-helper, append semantics, and tag the fallback middleware ([#107](https://github.com/anthropics/anthropic-sdk-typescript/issues/107)) ([106bea0](https://github.com/anthropics/anthropic-sdk-typescript/commit/106bea081439ece2cb0170e56b24c5f039af5e16))


### Chores

* **api:** add support for new refusal category ([b38fd01](https://github.com/anthropics/anthropic-sdk-typescript/commit/b38fd01d15bcd519aa66cd640a8ad40310ae9d01))
* **api:** add support for sending User Profile ID in request headers ([198583e](https://github.com/anthropics/anthropic-sdk-typescript/commit/198583e2fc3236f62a85ef7be0bfdfdea2164264))

## 0.105.0 (2026-06-18)

Full Changelog: [sdk-v0.104.2...sdk-v0.105.0](https://github.com/anthropics/anthropic-sdk-typescript/compare/sdk-v0.104.2...sdk-v0.105.0)

### Features

* **api:** add support for new code_execution_20260120 tool ([8dc2b54](https://github.com/anthropics/anthropic-sdk-typescript/commit/8dc2b54ee9f19cfc0a8f5cb49d0e1b93f4a4cadd))
* **stream:** lazily parse partial tool json input ([#99](https://github.com/anthropics/anthropic-sdk-typescript/issues/99)) ([e55ceee](https://github.com/anthropics/anthropic-sdk-typescript/commit/e55ceee5e3053ada96a7fe008b1fd6ebc0e42544))


### Chores

* **internal/deps:** bump swc to 1.15.40 ([#97](https://github.com/anthropics/anthropic-sdk-typescript/issues/97)) ([a1d4d75](https://github.com/anthropics/anthropic-sdk-typescript/commit/a1d4d7549251f88100f44b0350f6123c9cbea5ec))
* **internal:** use are the types wrong directly ([#94](https://github.com/anthropics/anthropic-sdk-typescript/issues/94)) ([3d362af](https://github.com/anthropics/anthropic-sdk-typescript/commit/3d362afd0aade3d18f10e61a5e4809c0bd495768))
* **tests:** stop using deprecated models ([#98](https://github.com/anthropics/anthropic-sdk-typescript/issues/98)) ([65ae1af](https://github.com/anthropics/anthropic-sdk-typescript/commit/65ae1afee1bb76179c58e1758a48d668e3fcf7b3))

## 0.104.2 (2026-06-15)

Full Changelog: [sdk-v0.104.1...sdk-v0.104.2](https://github.com/anthropics/anthropic-sdk-typescript/compare/sdk-v0.104.1...sdk-v0.104.2)

### Chores

* **api:** remove retired models from API and SDKs ([a942876](https://github.com/anthropics/anthropic-sdk-typescript/commit/a94287690a383ba34aa0d2ad9e0262eeb9241bd3))

## 0.104.1 (2026-06-09)

Full Changelog: [sdk-v0.104.0...sdk-v0.104.1](https://github.com/anthropics/anthropic-sdk-typescript/compare/sdk-v0.104.0...sdk-v0.104.1)

### Bug Fixes

* **api:** add `frontier_llm` refusal category ([465e686](https://github.com/anthropics/anthropic-sdk-typescript/commit/465e6866d66952c0a0a9eb2c465b2e4389da58f1))

## 0.104.0 (2026-06-09)

Full Changelog: [sdk-v0.103.0...sdk-v0.104.0](https://github.com/anthropics/anthropic-sdk-typescript/compare/sdk-v0.103.0...sdk-v0.104.0)

### Features

* **api:** add support for Managed Agents deployments and environment variable credentials ([d01e38b](https://github.com/anthropics/anthropic-sdk-typescript/commit/d01e38b5b6f62400450b727d9724ea00a6b1eaf5))

## 0.103.0 (2026-06-09)

Full Changelog: [sdk-v0.102.0...sdk-v0.103.0](https://github.com/anthropics/anthropic-sdk-typescript/compare/sdk-v0.102.0...sdk-v0.103.0)

### Features

* **api:** add support for claude-mythos-5 and claude-fable-5, with support for server-side fallbacks on refusal ([cc337f7](https://github.com/anthropics/anthropic-sdk-typescript/commit/cc337f72dcf22d2ffd92f511918330f37ffab652))
* **client:** adds client-side fallbacks middleware for API providers that do not support server-side fallbacks ([cc337f7](https://github.com/anthropics/anthropic-sdk-typescript/commit/cc337f72dcf22d2ffd92f511918330f37ffab652))
* **middleware:** add ctx.logger ([#55](https://github.com/anthropics/anthropic-sdk-typescript/issues/55)) ([edd1454](https://github.com/anthropics/anthropic-sdk-typescript/commit/edd14544173cf60ee2a2bf01acbf14e50bcfdaaa))


### Bug Fixes

* **client:** 3p middleware ordering ([#53](https://github.com/anthropics/anthropic-sdk-typescript/issues/53)) ([2a4c339](https://github.com/anthropics/anthropic-sdk-typescript/commit/2a4c339e6887aa2e8e1278c7b22d3732cf64a76c))

## 0.102.0 (2026-06-06)

Full Changelog: [sdk-v0.101.0...sdk-v0.102.0](https://github.com/anthropics/anthropic-sdk-typescript/compare/sdk-v0.101.0...sdk-v0.102.0)

### Features

* **api:** small updates to Managed Agents types ([8ba4f92](https://github.com/anthropics/anthropic-sdk-typescript/commit/8ba4f92df32eb434503b8c69bc7328adc5edcbec))


### Bug Fixes

* **client:** run middleware before request signing ([#45](https://github.com/anthropics/anthropic-sdk-typescript/issues/45)) ([95f1a4a](https://github.com/anthropics/anthropic-sdk-typescript/commit/95f1a4a406c95aa31855fa1178fedfcb19978e16))

## 0.101.0 (2026-06-05)

Full Changelog: [sdk-v0.100.1...sdk-v0.101.0](https://github.com/anthropics/anthropic-sdk-typescript/compare/sdk-v0.100.1...sdk-v0.101.0)

### Features

* **client:** add support for middleware ([9b01120](https://github.com/anthropics/anthropic-sdk-typescript/commit/9b011207965540211cefb19d44d758b7942aedab))


### Bug Fixes

* apply request timeout to inner fetch only, not middleware chain ([#40](https://github.com/anthropics/anthropic-sdk-typescript/issues/40)) ([25c13f6](https://github.com/anthropics/anthropic-sdk-typescript/commit/25c13f6183391f006396f16a9bd9a2c2f710d52c))
* **streaming:** carry stop_details through beta message_delta accumulation ([ed3fec7](https://github.com/anthropics/anthropic-sdk-typescript/commit/ed3fec7ace406fe4b0ca3494439061695dabf475))
* **streaming:** correctly parse json numbers with scientific notation ([#9](https://github.com/anthropics/anthropic-sdk-typescript/issues/9)) ([7d5e642](https://github.com/anthropics/anthropic-sdk-typescript/commit/7d5e6422dc5b58bc991c1587c4f1a0e8e753f2a5))


### Chores

* **internal:** fix artifact url ([925ec27](https://github.com/anthropics/anthropic-sdk-typescript/commit/925ec276fa97baf63d3643f24430bd2a8302c5dc))
* **internal:** fix branch names ([fa3cf2c](https://github.com/anthropics/anthropic-sdk-typescript/commit/fa3cf2c491f0ed274dc7839779f7fd91c15b5dbf))
* **internal:** update private repo name ([a8ac213](https://github.com/anthropics/anthropic-sdk-typescript/commit/a8ac213b8ce0955bd66f0b2f5bcecc2976867fb2))


### Documentation

* point security reports to Anthropic's HackerOne program ([#16](https://github.com/anthropics/anthropic-sdk-typescript/issues/16)) ([5c7912c](https://github.com/anthropics/anthropic-sdk-typescript/commit/5c7912c36e0210c6cbc773a32a7ba983aaf611df))

## 0.100.1 (2026-05-29)

Full Changelog: [sdk-v0.100.0...sdk-v0.100.1](https://github.com/anthropics/anthropic-sdk-typescript/compare/sdk-v0.100.0...sdk-v0.100.1)

### Bug Fixes

* **streaming:** carry encrypted_content on beta compaction blocks ([#1025](https://github.com/anthropics/anthropic-sdk-typescript/issues/1025)) ([eccddf3](https://github.com/anthropics/anthropic-sdk-typescript/commit/eccddf3ed28645bceed2f3b6eb7826466377f1e8))


### Chores

* **client:** update lockfiles to have proper dependencies on standardwebhooks ([5e9b523](https://github.com/anthropics/anthropic-sdk-typescript/commit/5e9b5237e53aefda65637bd11eb0d07f50bbc952))

## 0.100.0 (2026-05-28)

Full Changelog: [sdk-v0.99.0...sdk-v0.100.0](https://github.com/anthropics/anthropic-sdk-typescript/compare/sdk-v0.99.0...sdk-v0.100.0)

### Features

* **api:** Add support for claude-opus-4-8, mid-conversation system blocks, and usage.output_tokens_details ([bb0bf27](https://github.com/anthropics/anthropic-sdk-typescript/commit/bb0bf278ea0afdf383b6ea711cadf3ab788ea84a))


### Documentation

* replace literal newlines ([66ba142](https://github.com/anthropics/anthropic-sdk-typescript/commit/66ba1421737231e50bcef295b4437ce60cc90be2))

## 0.99.0 (2026-05-27)

Full Changelog: [sdk-v0.98.1...sdk-v0.99.0](https://github.com/anthropics/anthropic-sdk-typescript/compare/sdk-v0.98.1...sdk-v0.99.0)

### Features

* support custom file size caps ([#1029](https://github.com/anthropics/anthropic-sdk-typescript/issues/1029)) ([814cd4c](https://github.com/anthropics/anthropic-sdk-typescript/commit/814cd4c6b5b01e9640d52738d87fa61fc62991e7))


### Bug Fixes

* **streaming:** carry stop_details through message_delta accumulation ([#1027](https://github.com/anthropics/anthropic-sdk-typescript/issues/1027)) ([198bc27](https://github.com/anthropics/anthropic-sdk-typescript/commit/198bc277fdfccabe5e9f8a7723a2aa191b46af33))

## 0.98.1 (2026-05-26)

Full Changelog: [sdk-v0.98.0...sdk-v0.98.1](https://github.com/anthropics/anthropic-sdk-typescript/compare/sdk-v0.98.0...sdk-v0.98.1)

### Bug Fixes

* **client:** preserve directory prefix in skills.versions.create uploads ([#1024](https://github.com/anthropics/anthropic-sdk-typescript/issues/1024)) ([abbcd6a](https://github.com/anthropics/anthropic-sdk-typescript/commit/abbcd6a47d84bc6efcf259f0f803158847f255cf))


### Chores

* **client:** swap to using Trusted Publishing ([821a50e](https://github.com/anthropics/anthropic-sdk-typescript/commit/821a50ef1fd64270e09c026a3235a34c647cdfab))
* **examples:** rename managed-agents private-sandbox-worker example to self-hosted-sandbox-worker ([#1023](https://github.com/anthropics/anthropic-sdk-typescript/issues/1023)) ([49fe221](https://github.com/anthropics/anthropic-sdk-typescript/commit/49fe221fe444a72715a16e4ea2e318e54ba91d4a))

## 0.98.0 (2026-05-21)

Full Changelog: [sdk-v0.97.1...sdk-v0.98.0](https://github.com/anthropics/anthropic-sdk-typescript/compare/sdk-v0.97.1...sdk-v0.98.0)

### Features

* **api:** Add support for thinking-token-count beta for estimated tokens in thinking block deltas when streaming ([0528d47](https://github.com/anthropics/anthropic-sdk-typescript/commit/0528d47b0a390ee7f88d72f85ffe6079ae1c6c00))

## 0.97.1 (2026-05-19)

Full Changelog: [sdk-v0.97.0...sdk-v0.97.1](https://github.com/anthropics/anthropic-sdk-typescript/compare/sdk-v0.97.0...sdk-v0.97.1)

### Bug Fixes

* **runner:** skip tool calls SessionToolRunner does not own ([9987379](https://github.com/anthropics/anthropic-sdk-typescript/commit/9987379abeaf28b17edb5518ac229d2a6caa4bf6))

## 0.97.0 (2026-05-19)

Full Changelog: [sdk-v0.96.0...sdk-v0.97.0](https://github.com/anthropics/anthropic-sdk-typescript/compare/sdk-v0.96.0...sdk-v0.97.0)

### Features

* **client:** Add support for self-hosted sandboxes in CMA with sandbox helpers ([659a343](https://github.com/anthropics/anthropic-sdk-typescript/commit/659a343c820e316229715466b64e420428ee762b))


### Bug Fixes

* **typescript:** upgrade tsc-multi so that it works with Node 26 ([623f71c](https://github.com/anthropics/anthropic-sdk-typescript/commit/623f71c848ce9b3b88eb08e009b6b3d08a6e5c1c))


### Chores

* **tests:** remove redundant File import ([cf821fc](https://github.com/anthropics/anthropic-sdk-typescript/commit/cf821fcc06f84cb2150cc0ed4ddb862b5d67f633))

## 0.96.0 (2026-05-13)

Full Changelog: [sdk-v0.95.2...sdk-v0.96.0](https://github.com/anthropics/anthropic-sdk-typescript/compare/sdk-v0.95.2...sdk-v0.96.0)

### Features

* **api:** Add BetaManagedAgentsSearchResultBlock types ([08f02f3](https://github.com/anthropics/anthropic-sdk-typescript/commit/08f02f3d0c34a9563b17af40b227acf3b105f8a3))
* **api:** Add support for cache diagnostics beta ([eafbd6d](https://github.com/anthropics/anthropic-sdk-typescript/commit/eafbd6d78b81253c79cb861de6a9232b18eb60de))


### Bug Fixes

* **zod:** ensure only zod/v4 types are used ([#992](https://github.com/anthropics/anthropic-sdk-typescript/issues/992)) ([9e08bcc](https://github.com/anthropics/anthropic-sdk-typescript/commit/9e08bcc988697c195b31569b7519b7954aea6372))


### Chores

* **api:** spec updates ([27d64ef](https://github.com/anthropics/anthropic-sdk-typescript/commit/27d64ef828dc4ec11d44118a7ed1fcf83d67da0d))

## 0.95.2 (2026-05-11)

Full Changelog: [sdk-v0.95.1...sdk-v0.95.2](https://github.com/anthropics/anthropic-sdk-typescript/compare/sdk-v0.95.1...sdk-v0.95.2)

## 0.95.1 (2026-05-07)

Full Changelog: [sdk-v0.95.0...sdk-v0.95.1](https://github.com/anthropics/anthropic-sdk-typescript/compare/sdk-v0.95.0...sdk-v0.95.1)

### Chores

* redact api-key headers in debug logs ([fad8fee](https://github.com/anthropics/anthropic-sdk-typescript/commit/fad8feeb51d1b9bafaf85cf8345bb28627728e00))

## 0.95.0 (2026-05-06)

Full Changelog: [sdk-v0.94.0...sdk-v0.95.0](https://github.com/anthropics/anthropic-sdk-typescript/compare/sdk-v0.94.0...sdk-v0.95.0)

### Features

* **api:** add support for Managed Agents multiagents and outcomes, webhooks, vault validation ([e0c0e9b](https://github.com/anthropics/anthropic-sdk-typescript/commit/e0c0e9bef90b1919a5b806eb252e028981841e68))


### Bug Fixes

* **api:** Adjust webhook configuration ([deed3f6](https://github.com/anthropics/anthropic-sdk-typescript/commit/deed3f6290c0728dfc688e19117e1c01efb81a52))

## 0.94.0 (2026-05-05)

Full Changelog: [sdk-v0.93.0...sdk-v0.94.0](https://github.com/anthropics/anthropic-sdk-typescript/compare/sdk-v0.93.0...sdk-v0.94.0)

### Features

* **client:** allow targeting a workspace for OIDC federation token exchange ([bde6620](https://github.com/anthropics/anthropic-sdk-typescript/commit/bde6620d68c2dd9e8e641b4cfed8847486ff046f))

## 0.93.0 (2026-05-04)

Full Changelog: [sdk-v0.92.0...sdk-v0.93.0](https://github.com/anthropics/anthropic-sdk-typescript/compare/sdk-v0.92.0...sdk-v0.93.0)

### Features

* **client:** add Workload Identity Federation, interactive OAuth, and auth profiles ([d5d6abd](https://github.com/anthropics/anthropic-sdk-typescript/commit/d5d6abdb1976db389aca87553ffedab2414e0d77))

## 0.92.0 (2026-04-30)

Full Changelog: [sdk-v0.91.1...sdk-v0.92.0](https://github.com/anthropics/anthropic-sdk-typescript/compare/sdk-v0.91.1...sdk-v0.92.0)

### Features

* **api:** improve Managed Agents APIs ([ca1bf4a](https://github.com/anthropics/anthropic-sdk-typescript/commit/ca1bf4a9b278fddc7f082b1c4f2b3a3e4e20298d))
* support setting headers via env ([32f67d4](https://github.com/anthropics/anthropic-sdk-typescript/commit/32f67d47952b12bb930c8bbfe87ab2ba2aee1882))


### Bug Fixes

* **bedrock:** throw APIError for error events delivered in chunk frames ([#1021](https://github.com/anthropics/anthropic-sdk-typescript/issues/1021)) ([3ae887b](https://github.com/anthropics/anthropic-sdk-typescript/commit/3ae887b89bde1721c75dc9c9812cb9ac191ffc92))


### Chores

* **format:** run eslint and prettier separately ([7ce257c](https://github.com/anthropics/anthropic-sdk-typescript/commit/7ce257c1b1ad9ff4e1cee19e82851bcb65e0e044))
* **internal:** codegen related update ([f08cc77](https://github.com/anthropics/anthropic-sdk-typescript/commit/f08cc771efd596026f4247ecff418e7ef6a3b38a))

## 0.91.1 (2026-04-24)

Full Changelog: [sdk-v0.91.0...sdk-v0.91.1](https://github.com/anthropics/anthropic-sdk-typescript/compare/sdk-v0.91.0...sdk-v0.91.1)

### Bug Fixes

* **memory:** use restrictive file mode for memory files ([#901](https://github.com/anthropics/anthropic-sdk-typescript/issues/901)) ([6db3b7e](https://github.com/anthropics/anthropic-sdk-typescript/commit/6db3b7e2218430971cbc137081b5a55ad593fca8))


### Chores

* **formatter:** run prettier and eslint separately ([974d22f](https://github.com/anthropics/anthropic-sdk-typescript/commit/974d22fcf607b942bff3376c699bc3f6cb3b3ae5))

## 0.91.0 (2026-04-23)

Full Changelog: [sdk-v0.90.0...sdk-v0.91.0](https://github.com/anthropics/anthropic-sdk-typescript/compare/sdk-v0.90.0...sdk-v0.91.0)

### Features

* **api:** CMA Memory public beta ([ddf732f](https://github.com/anthropics/anthropic-sdk-typescript/commit/ddf732f5f35c123f963fa270669e35707a2e3f7f))
* **bedrock:** use auth header for mantle client ([#866](https://github.com/anthropics/anthropic-sdk-typescript/issues/866)) ([aec801a](https://github.com/anthropics/anthropic-sdk-typescript/commit/aec801afc7d37d9e8ca1471748ca599b442cbce4))


### Bug Fixes

* **api:** fix errors in api spec ([ae10768](https://github.com/anthropics/anthropic-sdk-typescript/commit/ae1076848587c6f994b45e3030269a635d38bc0b))
* **api:** restore missing features ([1a5b47b](https://github.com/anthropics/anthropic-sdk-typescript/commit/1a5b47b6895ee2c47af8adea1f403b76dd3ca62f))


### Chores

* **internal:** more robust bootstrap script ([7716e19](https://github.com/anthropics/anthropic-sdk-typescript/commit/7716e19f7fceeb63bb20b9e4df904a021ae705dc))
* **tests:** bump steady to v0.22.1 ([219a971](https://github.com/anthropics/anthropic-sdk-typescript/commit/219a9717439a458189ac83633b2d5cd9f1ad7d25))

## 0.90.0 (2026-04-16)

Full Changelog: [sdk-v0.89.0...sdk-v0.90.0](https://github.com/anthropics/anthropic-sdk-typescript/compare/sdk-v0.89.0...sdk-v0.90.0)

### Features

* **api:** add claude-opus-4-7, token budgets and user_profiles ([b26134b](https://github.com/anthropics/anthropic-sdk-typescript/commit/b26134bb17508494b5588dab770d93bf16cbdeb1))


### Chores

* actually delete release-doctor.yml ([0fe984d](https://github.com/anthropics/anthropic-sdk-typescript/commit/0fe984d1f66e9dbf88cadbe010e00f02316396b1))
* **ci:** remove release-doctor workflow ([08e58bd](https://github.com/anthropics/anthropic-sdk-typescript/commit/08e58bd0bbb04d47116e731b475d684fc1f98906))

## 0.89.0 (2026-04-14)

Full Changelog: [sdk-v0.88.0...sdk-v0.89.0](https://github.com/anthropics/anthropic-sdk-typescript/compare/sdk-v0.88.0...sdk-v0.89.0)

### Features

* **api:** manual updates ([57c2a11](https://github.com/anthropics/anthropic-sdk-typescript/commit/57c2a11c61ef9dfdad49a3ab91c4c567d13d1f73))
* **api:** mark Sonnet and Opus 4 as deprecated ([eff41b7](https://github.com/anthropics/anthropic-sdk-typescript/commit/eff41b717f16435167e53c5227774ef5bf079523))


### Bug Fixes

* **streaming:** add missing events ([4c52919](https://github.com/anthropics/anthropic-sdk-typescript/commit/4c52919187d17c15d53b08d818d7dd9a5728267e))

## 0.88.0 (2026-04-10)

Full Changelog: [sdk-v0.87.0...sdk-v0.88.0](https://github.com/anthropics/anthropic-sdk-typescript/compare/sdk-v0.87.0...sdk-v0.88.0)

### Features

* vertex eu region ([#882](https://github.com/anthropics/anthropic-sdk-typescript/issues/882)) ([1933857](https://github.com/anthropics/anthropic-sdk-typescript/commit/193385760676b1c941a1f500aa91d0f7a3204b40))


### Documentation

* improve examples ([de4f483](https://github.com/anthropics/anthropic-sdk-typescript/commit/de4f483c1eb4f758116887da5d19305eccb6f8f4))
* update examples ([454e1c5](https://github.com/anthropics/anthropic-sdk-typescript/commit/454e1c594cfd420eb11e891baefbf6a6530d7131))

## 0.87.0 (2026-04-09)

Full Changelog: [sdk-v0.86.1...sdk-v0.87.0](https://github.com/anthropics/anthropic-sdk-typescript/compare/sdk-v0.86.1...sdk-v0.87.0)

### Features

* **api:** Add beta advisor tool ([1e99a8d](https://github.com/anthropics/anthropic-sdk-typescript/commit/1e99a8db387b8dbc2ce5cd43e3c4e4ca440aa01b))

## 0.86.1 (2026-04-08)

Full Changelog: [sdk-v0.86.0...sdk-v0.86.1](https://github.com/anthropics/anthropic-sdk-typescript/compare/sdk-v0.86.0...sdk-v0.86.1)

### Chores

* update @anthropic-ai/sdk dependency version ([#870](https://github.com/anthropics/anthropic-sdk-typescript/issues/870)) ([036342b](https://github.com/anthropics/anthropic-sdk-typescript/commit/036342bdbf9867e223465510d4a39146f1b721dd))

## 0.86.0 (2026-04-08)

Full Changelog: [sdk-v0.85.0...sdk-v0.86.0](https://github.com/anthropics/anthropic-sdk-typescript/compare/sdk-v0.85.0...sdk-v0.86.0)

### Features

* **api:** add support for Claude Managed Agents ([2ef732a](https://github.com/anthropics/anthropic-sdk-typescript/commit/2ef732a1df5cfb4bf65f274e3662c5fb8fe78af4))


### Chores

* **internal:** codegen related update ([d644830](https://github.com/anthropics/anthropic-sdk-typescript/commit/d644830d59179881abe4ba2a2d56d17aa784a8c3))

## 0.85.0 (2026-04-07)

Full Changelog: [sdk-v0.84.0...sdk-v0.85.0](https://github.com/anthropics/anthropic-sdk-typescript/compare/sdk-v0.84.0...sdk-v0.85.0)

### Features

* **client:** Create Bedrock Mantle client ([#810](https://github.com/anthropics/anthropic-sdk-typescript/issues/810)) ([2f1f4a1](https://github.com/anthropics/anthropic-sdk-typescript/commit/2f1f4a1f565a6c12afc1dd7fd98d2adf735dd68b))

## 0.84.0 (2026-04-07)

Full Changelog: [sdk-v0.83.0...sdk-v0.84.0](https://github.com/anthropics/anthropic-sdk-typescript/compare/sdk-v0.83.0...sdk-v0.84.0)

### Features

* **api:** Add support for claude-mythos-preview ([d4057b0](https://github.com/anthropics/anthropic-sdk-typescript/commit/d4057b0a9559d9a620e6a398a4199f5a416bc7a6))
* **tools:** add AbortSignal support for tool runner ([#848](https://github.com/anthropics/anthropic-sdk-typescript/issues/848)) ([972d591](https://github.com/anthropics/anthropic-sdk-typescript/commit/972d5918a4d24b15686c8c407860cbfed4215ffa))

## 0.83.0 (2026-04-03)

Full Changelog: [sdk-v0.82.0...sdk-v0.83.0](https://github.com/anthropics/anthropic-sdk-typescript/compare/sdk-v0.82.0...sdk-v0.83.0)

### Features

* **vertex:** add support for US multi-region endpoint ([5e5aea7](https://github.com/anthropics/anthropic-sdk-typescript/commit/5e5aea72e8af1d0cd0af7770f7c98a716fa24629))
* **vertex:** add support for US multi-region endpoint ([0de0e98](https://github.com/anthropics/anthropic-sdk-typescript/commit/0de0e98aace311d7f6b5617b597d73324de73e2f))


### Bug Fixes

* **client:** dont upload aws artifact ([#844](https://github.com/anthropics/anthropic-sdk-typescript/issues/844)) ([d1a31fc](https://github.com/anthropics/anthropic-sdk-typescript/commit/d1a31fcd591d61d3bd2a4cb1b0b5cfcf2f66f5fe))


### Chores

* **client:** deprecate client-side compaction helpers ([1926e87](https://github.com/anthropics/anthropic-sdk-typescript/commit/1926e870393b653ac87c4fb9e521a8a44786ab49))
* **client:** internal updates ([3d64763](https://github.com/anthropics/anthropic-sdk-typescript/commit/3d6476315480508cff8462a5b4523944579dbd32))

## 0.82.0 (2026-04-01)

Full Changelog: [sdk-v0.81.0...sdk-v0.82.0](https://github.com/anthropics/anthropic-sdk-typescript/compare/sdk-v0.81.0...sdk-v0.82.0)

### Features

* **api:** add structured stop_details to message responses ([031328a](https://github.com/anthropics/anthropic-sdk-typescript/commit/031328a1b43ec72fb4bb5a77c79ee6c275694a20))
* prepare aws package ([#782](https://github.com/anthropics/anthropic-sdk-typescript/issues/782)) ([f351d4d](https://github.com/anthropics/anthropic-sdk-typescript/commit/f351d4dfeb57b48bcb126686dc608493813262da))
* support API keys in Bedrock SDK ([#824](https://github.com/anthropics/anthropic-sdk-typescript/issues/824)) ([be6c608](https://github.com/anthropics/anthropic-sdk-typescript/commit/be6c608bf0de9ceb2c09974b28f7f80db96ed42e))


### Chores

* **tests:** bump steady to v0.20.2 ([6cf12cc](https://github.com/anthropics/anthropic-sdk-typescript/commit/6cf12cc819733e241b3a1effaff3fcbc96e94476))

## 0.81.0 (2026-03-31)

Full Changelog: [sdk-v0.80.0...sdk-v0.81.0](https://github.com/anthropics/anthropic-sdk-typescript/compare/sdk-v0.80.0...sdk-v0.81.0)

### Features

* add .type field to APIError for error kind identification ([#790](https://github.com/anthropics/anthropic-sdk-typescript/issues/790)) ([4bf637d](https://github.com/anthropics/anthropic-sdk-typescript/commit/4bf637d962c2203ca7977d4e5447e2b083e29188))


### Bug Fixes

* **memory:** append path separator in validatePath prefix check ([0ac69b3](https://github.com/anthropics/anthropic-sdk-typescript/commit/0ac69b3438ee9c96b21a7d3c39c07b7cdb6995d9))


### Chores

* **ci:** run builds on CI even if only spec metadata changed ([70b657a](https://github.com/anthropics/anthropic-sdk-typescript/commit/70b657aac1be76e941885dfe9d683c45a57ad005))
* **ci:** skip lint on metadata-only changes ([69bdc94](https://github.com/anthropics/anthropic-sdk-typescript/commit/69bdc94a16e5402b8fd19d54a1f4695cba834dbb))
* **internal:** codegen related update ([7ff7390](https://github.com/anthropics/anthropic-sdk-typescript/commit/7ff7390029867195adf78e6dbfaa43d8bb0a9720))
* **internal:** update gitignore ([46d6667](https://github.com/anthropics/anthropic-sdk-typescript/commit/46d66675d59da125c0a00cc8feb6a13bc6105637))
* **internal:** update multipart form array serialization ([d55b07d](https://github.com/anthropics/anthropic-sdk-typescript/commit/d55b07d4f791763738fd54a032cd421b6d16d151))
* **tests:** bump steady to v0.19.4 ([4957a5e](https://github.com/anthropics/anthropic-sdk-typescript/commit/4957a5e65bdc77528f81c123ec2865784c064055))
* **tests:** bump steady to v0.19.5 ([c511ae0](https://github.com/anthropics/anthropic-sdk-typescript/commit/c511ae042129805400c5286a02d3c45f49e51ca6))
* **tests:** bump steady to v0.19.6 ([6d2b4b9](https://github.com/anthropics/anthropic-sdk-typescript/commit/6d2b4b910a687c2cf73bb51450ce24c704fdc384))
* **tests:** bump steady to v0.19.7 ([d6cff9d](https://github.com/anthropics/anthropic-sdk-typescript/commit/d6cff9d2c8688fb95dc6af0f89ae33480f9758e0))
* **tests:** bump steady to v0.20.1 ([284561f](https://github.com/anthropics/anthropic-sdk-typescript/commit/284561fe36b244f5b6ab624ec2608c07f71f476e))

## 0.80.0 (2026-03-18)

Full Changelog: [sdk-v0.79.0...sdk-v0.80.0](https://github.com/anthropics/anthropic-sdk-typescript/compare/sdk-v0.79.0...sdk-v0.80.0)

### Features

* **api:** manual updates ([dd12f1a](https://github.com/anthropics/anthropic-sdk-typescript/commit/dd12f1a29c4a8f4554caa8c7023bddadfb69e9b0))
* **api:** manual updates ([9c0a077](https://github.com/anthropics/anthropic-sdk-typescript/commit/9c0a0778d73ffe2f84cf4a3d593f8f645d776b02))


### Chores

* **internal:** tweak CI branches ([4a5819e](https://github.com/anthropics/anthropic-sdk-typescript/commit/4a5819e9e820a926add4df134a6a4d6d0e65c196))

## 0.79.0 (2026-03-16)

Full Changelog: [sdk-v0.78.0...sdk-v0.79.0](https://github.com/anthropics/anthropic-sdk-typescript/compare/sdk-v0.78.0...sdk-v0.79.0)

### Features

* add support for filesystem memory tools ([#599](https://github.com/anthropics/anthropic-sdk-typescript/issues/599)) ([1064199](https://github.com/anthropics/anthropic-sdk-typescript/commit/106419918ec0098cd74df5541dd7fd9134268f6e))
* **api:** chore(config): clean up model enum list ([#31](https://github.com/anthropics/anthropic-sdk-typescript/issues/31)) ([07727a6](https://github.com/anthropics/anthropic-sdk-typescript/commit/07727a63c4d3685a20de3067a563396b2d2adbb2))
* **api:** GA thinking-display-setting ([4dc8df4](https://github.com/anthropics/anthropic-sdk-typescript/commit/4dc8df4b7d098b7e748ca952ac18e5e22264a4c8))
* **tests:** update mock server ([e5c3be9](https://github.com/anthropics/anthropic-sdk-typescript/commit/e5c3be981177874b4f9ab5d1a56e4c8cfb7a6744))


### Bug Fixes

* **docs/contributing:** correct pnpm link command ([16bf66c](https://github.com/anthropics/anthropic-sdk-typescript/commit/16bf66c4ab9334f2f817f29e8834ff82f1689e9e))
* **internal:** skip tests that depend on mock server ([07417e5](https://github.com/anthropics/anthropic-sdk-typescript/commit/07417e521b35b01670cb0334aa3f23e77ba38cbc))
* **zod:** use v4 import path for Zod ^3.25 compatibility ([#925](https://github.com/anthropics/anthropic-sdk-typescript/issues/925)) ([c6c0ac8](https://github.com/anthropics/anthropic-sdk-typescript/commit/c6c0ac8a3091ad83890fb6813e4a0ee2a6e45bba))


### Chores

* **client:** remove unused import ([3827ab5](https://github.com/anthropics/anthropic-sdk-typescript/commit/3827ab5d56d37b659cfa7b25f16a42f41ad99b29))
* **internal:** codegen related update ([2c1fc10](https://github.com/anthropics/anthropic-sdk-typescript/commit/2c1fc106f8c83a13bda1a7f755e53120b3c3919d))
* **internal:** improve import alias names ([5b9615b](https://github.com/anthropics/anthropic-sdk-typescript/commit/5b9615b51007cc0bb9cea9de9dc5f2acc9fa77e8))
* **internal:** move stringifyQuery implementation to internal function ([16239f3](https://github.com/anthropics/anthropic-sdk-typescript/commit/16239f3bd4efddaf01a35a182014131e983ee738))
* **internal:** update dependencies to address dependabot vulnerabilities ([6fdea5e](https://github.com/anthropics/anthropic-sdk-typescript/commit/6fdea5ebdf767da93bff7e55a7035772610ba287))
* **mcp-server:** improve instructions ([66e5363](https://github.com/anthropics/anthropic-sdk-typescript/commit/66e5363c114c2c5950a4a1674c1264c30619bc43))
* remove accidentally committed file ([#929](https://github.com/anthropics/anthropic-sdk-typescript/issues/929)) ([0989113](https://github.com/anthropics/anthropic-sdk-typescript/commit/0989113a5a34fbf85a2a0f87b5ab78ea7d297fd4))
* **tests:** unskip tests that are now supported in steady ([616a98a](https://github.com/anthropics/anthropic-sdk-typescript/commit/616a98a2363b3c77ebd4bc54eaae1b9003d323f9))


### Documentation

* streamline and standardize docs ([#687](https://github.com/anthropics/anthropic-sdk-typescript/issues/687)) ([dbdc5d3](https://github.com/anthropics/anthropic-sdk-typescript/commit/dbdc5d3c8246732c9b477a1503618243e13e9bd6))

## 0.78.0 (2026-02-19)

Full Changelog: [sdk-v0.77.0...sdk-v0.78.0](https://github.com/anthropics/anthropic-sdk-typescript/compare/sdk-v0.77.0...sdk-v0.78.0)

### Features

* **api:** Add top-level cache control (automatic caching) ([1e2f83d](https://github.com/anthropics/anthropic-sdk-typescript/commit/1e2f83d0bb2c3e98302d1b17fcb4888b17889f6d))


### Bug Fixes

* **bedrock:** eliminate race condition in AWS credential resolution ([#901](https://github.com/anthropics/anthropic-sdk-typescript/issues/901)) ([e5a101d](https://github.com/anthropics/anthropic-sdk-typescript/commit/e5a101d060cdce65872ec787e792c94799dcc295))
* **client:** format batches test file ([821e9bf](https://github.com/anthropics/anthropic-sdk-typescript/commit/821e9bf13db32c8b632352292948f64a057a9d55))
* **tests:** fix issue in batches test ([5f4ccf8](https://github.com/anthropics/anthropic-sdk-typescript/commit/5f4ccf8779e69226a5c9307e3422f6779e8fda6b))


### Chores

* update mock server docs ([25d337f](https://github.com/anthropics/anthropic-sdk-typescript/commit/25d337f484b9236b03e26e1f4c67b1a2d96c6c23))

## 0.77.0 (2026-02-18)

Full Changelog: [sdk-v0.76.0...sdk-v0.77.0](https://github.com/anthropics/anthropic-sdk-typescript/compare/sdk-v0.76.0...sdk-v0.77.0)

### Features

* **api:** fix shared UserLocation and error code types ([c84038f](https://github.com/anthropics/anthropic-sdk-typescript/commit/c84038f4eddafc2c5415ab4eaef40326b7af376c))


### Bug Fixes

* add backward-compat namespace re-exports for UserLocation ([#706](https://github.com/anthropics/anthropic-sdk-typescript/issues/706)) ([b88834f](https://github.com/anthropics/anthropic-sdk-typescript/commit/b88834fc82bb9d1ae0cf16bd264d5ef4d1edbcff))

## 0.76.0 (2026-02-18)

Full Changelog: [sdk-v0.75.0...sdk-v0.76.0](https://github.com/anthropics/anthropic-sdk-typescript/compare/sdk-v0.75.0...sdk-v0.76.0)

### Features

* **api:** manual updates ([25fe41c](https://github.com/anthropics/anthropic-sdk-typescript/commit/25fe41cdf61a1d8c0a5700955bf3c00f28900339))

## 0.75.0 (2026-02-17)

Full Changelog: [sdk-v0.74.0...sdk-v0.75.0](https://github.com/anthropics/anthropic-sdk-typescript/compare/sdk-v0.74.0...sdk-v0.75.0)

### Features

* **api:** Releasing claude-sonnet-4-6 ([d75e1c0](https://github.com/anthropics/anthropic-sdk-typescript/commit/d75e1c07bf8c1082610c6493eaa2864a9c042ae8))


### Bug Fixes

* **api:** fix spec errors ([aa99e46](https://github.com/anthropics/anthropic-sdk-typescript/commit/aa99e46bbb1d7d8bbc79a1fd974091bc87d75688))
* **tests:** fix erroneous speed tests  ([#699](https://github.com/anthropics/anthropic-sdk-typescript/issues/699)) ([fcac1ca](https://github.com/anthropics/anthropic-sdk-typescript/commit/fcac1ca6d25051073e4e13470730fbb1872926e7))


### Chores

* **internal/client:** fix form-urlencoded requests ([cba82b4](https://github.com/anthropics/anthropic-sdk-typescript/commit/cba82b422f5f6d64d127b367ec247bb4953f75ef))
* **internal:** avoid type checking errors with ts-reset ([c723296](https://github.com/anthropics/anthropic-sdk-typescript/commit/c723296478726adece8fbc72d2b0bf434e83eee8))
* **readme:** change badge color to blue ([3f7e788](https://github.com/anthropics/anthropic-sdk-typescript/commit/3f7e7881ce851049fb1aa208d52eaa3796b6b6e1))

## 0.74.0 (2026-02-07)

Full Changelog: [sdk-v0.73.0...sdk-v0.74.0](https://github.com/anthropics/anthropic-sdk-typescript/compare/sdk-v0.73.0...sdk-v0.74.0)

### Features

* **api:** enabling fast-mode in claude-opus-4-6 ([e337981](https://github.com/anthropics/anthropic-sdk-typescript/commit/e337981a7b7dad1dc3d836b1dcfbc7c61e5e13eb))

## 0.73.0 (2026-02-05)

Full Changelog: [sdk-v0.72.1...sdk-v0.73.0](https://github.com/anthropics/anthropic-sdk-typescript/compare/sdk-v0.72.1...sdk-v0.73.0)

### Features

* **api:** Release Claude Opus 4.6, adaptive thinking, and other features ([f741f92](https://github.com/anthropics/anthropic-sdk-typescript/commit/f741f921d10e020d3c67c7a3f8442f0c4adf229d))


### Bug Fixes

* **client:** avoid memory leak in abort signal listener ([#895](https://github.com/anthropics/anthropic-sdk-typescript/issues/895)) ([3bdd153](https://github.com/anthropics/anthropic-sdk-typescript/commit/3bdd153c43280adf233a2d7d7d9bb55cd5ad4c26))
* **client:** avoid memory leak with abort signals ([53e47df](https://github.com/anthropics/anthropic-sdk-typescript/commit/53e47dfa6985e6a206c475b8c920b8a97c27e17e))
* **client:** avoid removing abort listener too early ([cd6e832](https://github.com/anthropics/anthropic-sdk-typescript/commit/cd6e83255a2e5644872902ee878c9aba881976cb))


### Chores

* **client:** do not parse responses with empty content-length ([2be2df9](https://github.com/anthropics/anthropic-sdk-typescript/commit/2be2df928d1564286cddc9765fd9959f9649d314))
* **client:** restructure abort controller binding ([0eeacb6](https://github.com/anthropics/anthropic-sdk-typescript/commit/0eeacb6c310d961e09ac3d00b4b2e50957b31e2f))
* **internal:** fix pagination internals not accepting option promises ([7c23a3f](https://github.com/anthropics/anthropic-sdk-typescript/commit/7c23a3f93d039116845b045ede8863ffbafbad85))
* remove claude-code-review workflow ([#644](https://github.com/anthropics/anthropic-sdk-typescript/issues/644)) ([ad09c76](https://github.com/anthropics/anthropic-sdk-typescript/commit/ad09c76b0d323c0a867d23f765f20909cddbd885))

## 0.72.1 (2026-01-30)

Full Changelog: [sdk-v0.72.0...sdk-v0.72.1](https://github.com/anthropics/anthropic-sdk-typescript/compare/sdk-v0.72.0...sdk-v0.72.1)

### Bug Fixes

* **client:** remove OutputFormat exports from index.ts ([bf2cf08](https://github.com/anthropics/anthropic-sdk-typescript/commit/bf2cf081eedb1fef7270c042ba24dfc9f474cab0))

## 0.72.0 (2026-01-29)

Full Changelog: [sdk-v0.71.2...sdk-v0.72.0](https://github.com/anthropics/anthropic-sdk-typescript/compare/sdk-v0.71.2...sdk-v0.72.0)

### Features

* **api:** add support for Structured Outputs in the Messages API ([eeb7fab](https://github.com/anthropics/anthropic-sdk-typescript/commit/eeb7fabbedb4cd381addb49e02e77574324af43a))
* **api:** migrate sending message format in output_config rather than output_format ([99f4066](https://github.com/anthropics/anthropic-sdk-typescript/commit/99f40668ee2c1b25f527eb34f41eadf79550a73f))
* **ci:** add breaking change detection workflow ([b181568](https://github.com/anthropics/anthropic-sdk-typescript/commit/b181568601537957f91f7123420d8d0f4625c2b7))
* **client:** migrate structured output format ([#625](https://github.com/anthropics/anthropic-sdk-typescript/issues/625)) ([abcdddc](https://github.com/anthropics/anthropic-sdk-typescript/commit/abcdddcec1c06126405115b2cd63ecde9ec2441b))
* **helpers:** add MCP SDK helper functions ([#610](https://github.com/anthropics/anthropic-sdk-typescript/issues/610)) ([b6c3963](https://github.com/anthropics/anthropic-sdk-typescript/commit/b6c396320323e93c31d23fcfa779765c23337c8a))


### Bug Fixes

* **mcp:** correct code tool API endpoint ([4bd6ad6](https://github.com/anthropics/anthropic-sdk-typescript/commit/4bd6ad6a15ad5c11abb4ba2f9ac8c5d9aa756fec))
* **mcp:** return correct lines on typescript errors ([c425959](https://github.com/anthropics/anthropic-sdk-typescript/commit/c425959190cf04b4b14dfd83334ce2b854badbd1))


### Chores

* break long lines in snippets into multiline ([2c44e2d](https://github.com/anthropics/anthropic-sdk-typescript/commit/2c44e2d92b37769eba9dad65a89315cd5a772e99))
* **ci:** Add Claude Code GitHub Workflow ([#612](https://github.com/anthropics/anthropic-sdk-typescript/issues/612)) ([28a9a00](https://github.com/anthropics/anthropic-sdk-typescript/commit/28a9a00d902ae87b9dcd9942a3571dc09976eb5b))
* **ci:** fix multi package publishing ([b9e3ab9](https://github.com/anthropics/anthropic-sdk-typescript/commit/b9e3ab9b74ba29c2675d08546dd417fbd62456a6))
* **ci:** upgrade `actions/github-script` ([ff9dd44](https://github.com/anthropics/anthropic-sdk-typescript/commit/ff9dd44c3435bdda56db6fbad09e25c714401a44))
* **internal:** codegen related update ([754de58](https://github.com/anthropics/anthropic-sdk-typescript/commit/754de5895cdbf54c82bda835aa5e6cf717c9982f))
* **internal:** codegen related update ([cb411e4](https://github.com/anthropics/anthropic-sdk-typescript/commit/cb411e4a1638e15570eb774500c1a022d4be41ae))
* **internal:** update `actions/checkout` version ([c0057be](https://github.com/anthropics/anthropic-sdk-typescript/commit/c0057be99f9b3e01960640cc57befa832954df47))
* **internal:** upgrade babel, qs, js-yaml ([494d9ed](https://github.com/anthropics/anthropic-sdk-typescript/commit/494d9ed99f89e790d612245859a2dc57ec447598))
* **internal:** version bump ([24ecc83](https://github.com/anthropics/anthropic-sdk-typescript/commit/24ecc838b0adbb837b14fe24fac0895d81ea8891))
* **tests:** remove extraneous header test ([076a87c](https://github.com/anthropics/anthropic-sdk-typescript/commit/076a87cd41bad9e8bd5bb07fa1af0434321ce60b))


### Documentation

* tool use documentation link ([#873](https://github.com/anthropics/anthropic-sdk-typescript/issues/873)) ([664cdd6](https://github.com/anthropics/anthropic-sdk-typescript/commit/664cdd6bc91641bf610155d470a14c67a177a08d))
* update import paths for beta helpers ([#834](https://github.com/anthropics/anthropic-sdk-typescript/issues/834)) ([d08fd40](https://github.com/anthropics/anthropic-sdk-typescript/commit/d08fd40c7c8b3637963a7a042ce82624963597f6))
* update README with Claude branding ([#611](https://github.com/anthropics/anthropic-sdk-typescript/issues/611)) ([2a9a5f7](https://github.com/anthropics/anthropic-sdk-typescript/commit/2a9a5f7f94d2fe807bcc73aa6a3a92f8e50db763))

## 0.71.2 (2025-12-05)

Full Changelog: [sdk-v0.71.1...sdk-v0.71.2](https://github.com/anthropics/anthropic-sdk-typescript/compare/sdk-v0.71.1...sdk-v0.71.2)

### Bug Fixes

* **streams:** ensure errors are catchable ([#856](https://github.com/anthropics/anthropic-sdk-typescript/issues/856)) ([a480eaf](https://github.com/anthropics/anthropic-sdk-typescript/commit/a480eafbcbebc83510446b6280f91f969de531f9))

## 0.71.1 (2025-12-04)

Full Changelog: [sdk-v0.71.0...sdk-v0.71.1](https://github.com/anthropics/anthropic-sdk-typescript/compare/sdk-v0.71.0...sdk-v0.71.1)

### Bug Fixes

* **parser:** use correct naming for parsed text blocks ([6472bcd](https://github.com/anthropics/anthropic-sdk-typescript/commit/6472bcd222f826a131d1abf20301a57749993d2f))
* **structured outputs:** ensure parsed is not enumerable ([860175f](https://github.com/anthropics/anthropic-sdk-typescript/commit/860175ff77caf258a0ed3a0177f53f3a4a771064)), closes [#857](https://github.com/anthropics/anthropic-sdk-typescript/issues/857)


### Chores

* add deprecation warnings for accessing .parsed ([ae7a637](https://github.com/anthropics/anthropic-sdk-typescript/commit/ae7a637b86f8fa318df2257564c0a71ae37c0381))
* **client:** fix logger property type ([e3e4d7c](https://github.com/anthropics/anthropic-sdk-typescript/commit/e3e4d7c40c986668ed46a3f4040d60bfd2c7e76b))
* **internal:** upgrade eslint ([5fbe661](https://github.com/anthropics/anthropic-sdk-typescript/commit/5fbe661d009446ab98c7b7488a8955238276b55e))

## 0.71.0 (2025-11-24)

Full Changelog: [sdk-v0.70.1...sdk-v0.71.0](https://github.com/anthropics/anthropic-sdk-typescript/compare/sdk-v0.70.1...sdk-v0.71.0)

### Features

* **api:** adds support for Claude Opus 4.5, Effort, Advance Tool Use Features, Autocompaction, and Computer Use v5 ([f3a0dac](https://github.com/anthropics/anthropic-sdk-typescript/commit/f3a0dac4c6248f4e06231868fd64eec8034a68ba))


### Chores

* fix ci errors ([8d96290](https://github.com/anthropics/anthropic-sdk-typescript/commit/8d9629004e35a77413a839c14874e323ced34f95))
* include publishConfig in all package.json files ([4c72960](https://github.com/anthropics/anthropic-sdk-typescript/commit/4c72960c5f494317d3f88816b941ffa103bf24d5))
* **readme:** fix example import ([4e8983a](https://github.com/anthropics/anthropic-sdk-typescript/commit/4e8983add6a035ea0a1dad2f84e68ead5cc9f29b))

## 0.70.1 (2025-11-20)

Full Changelog: [sdk-v0.70.0...sdk-v0.70.1](https://github.com/anthropics/anthropic-sdk-typescript/compare/sdk-v0.70.0...sdk-v0.70.1)

### Bug Fixes

* **structured outputs:** use correct beta header ([626662c](https://github.com/anthropics/anthropic-sdk-typescript/commit/626662cff81896fbbb691e0ed353eede4c463421))

## 0.70.0 (2025-11-18)

Full Changelog: [sdk-v0.69.0...sdk-v0.70.0](https://github.com/anthropics/anthropic-sdk-typescript/compare/sdk-v0.69.0...sdk-v0.70.0)

### Features

* add Foundry SDK ([40b0e87](https://github.com/anthropics/anthropic-sdk-typescript/commit/40b0e87047887dee3f9fab6e02fa65a1d728cf1e))

## 0.69.0 (2025-11-14)

Full Changelog: [sdk-v0.68.0...sdk-v0.69.0](https://github.com/anthropics/anthropic-sdk-typescript/compare/sdk-v0.68.0...sdk-v0.69.0)

### Features

* **api:** add support for structured outputs beta ([e6562d7](https://github.com/anthropics/anthropic-sdk-typescript/commit/e6562d72502030e6cf90a31192b21b23c0b03422))

## 0.68.0 (2025-10-28)

Full Changelog: [sdk-v0.67.1...sdk-v0.68.0](https://github.com/anthropics/anthropic-sdk-typescript/compare/sdk-v0.67.1...sdk-v0.68.0)

### Features

* **api:** add ability to clear thinking in context management ([d8707d3](https://github.com/anthropics/anthropic-sdk-typescript/commit/d8707d3cc9f7f2fe59c0b4d4c84c184dd47f8689))

## 0.67.1 (2025-10-28)

Full Changelog: [sdk-v0.67.0...sdk-v0.67.1](https://github.com/anthropics/anthropic-sdk-typescript/compare/sdk-v0.67.0...sdk-v0.67.1)

### Chores

* **api:** mark older sonnet models as deprecated ([64ad72d](https://github.com/anthropics/anthropic-sdk-typescript/commit/64ad72d04dcd1e229cf1ea1bdde35494822ee916))

## 0.67.0 (2025-10-16)

Full Changelog: [sdk-v0.66.0...sdk-v0.67.0](https://github.com/anthropics/anthropic-sdk-typescript/compare/sdk-v0.66.0...sdk-v0.67.0)

### Features

* **api:** adding support for agent skills ([0b7d97f](https://github.com/anthropics/anthropic-sdk-typescript/commit/0b7d97ff19d6e262eb484652e5ba344acbb2f1f0))

## 0.66.0 (2025-10-15)

Full Changelog: [sdk-v0.65.0...sdk-v0.66.0](https://github.com/anthropics/anthropic-sdk-typescript/compare/sdk-v0.65.0...sdk-v0.66.0)

### Features

* **api:** manual updates ([7605d04](https://github.com/anthropics/anthropic-sdk-typescript/commit/7605d046c41e5e9e8a5e2e28b9e6b3f996766dea))


### Bug Fixes

* **tool-runner:** fix unhandled promise error for streams ([4f6bc94](https://github.com/anthropics/anthropic-sdk-typescript/commit/4f6bc9476b3914c742dd5ef2302ca367c6a1169b))


### Chores

* **client:** add context-management-2025-06-27 beta header ([c6efc98](https://github.com/anthropics/anthropic-sdk-typescript/commit/c6efc98e9507ba41b9336687e78f9362345036f9))
* **client:** add model-context-window-exceeded-2025-08-26 beta header ([06d2513](https://github.com/anthropics/anthropic-sdk-typescript/commit/06d25137453f44717c0ed6abffd12669fab5e29f))
* **internal:** use npm pack for build uploads ([55c0ad7](https://github.com/anthropics/anthropic-sdk-typescript/commit/55c0ad7609d11e93a0cd048651dc6331b36581d9))
* **jsdoc:** fix [@link](https://github.com/link) annotations to refer only to parts of the package‘s public interface ([62c1b5e](https://github.com/anthropics/anthropic-sdk-typescript/commit/62c1b5ee6d2580eb9baa8ede08b24247d4457218))

## 0.65.0 (2025-09-29)

Full Changelog: [sdk-v0.64.0...sdk-v0.65.0](https://github.com/anthropics/anthropic-sdk-typescript/compare/sdk-v0.64.0...sdk-v0.65.0)

### Features

* **api:** adds support for Claude Sonnet 4.5 and context management features ([3f0b0fb](https://github.com/anthropics/anthropic-sdk-typescript/commit/3f0b0fb25317ebc60f970eddfee0e4a7cf6f6fb8))


### Chores

* **internal:** codegen related update ([724a2b1](https://github.com/anthropics/anthropic-sdk-typescript/commit/724a2b1a0cea4631ccdbef5a1b7cc69a767e6c41))
* **internal:** ignore .eslintcache ([56a5f30](https://github.com/anthropics/anthropic-sdk-typescript/commit/56a5f30285efab611c7c5bbbc3f308105ba0f031))

## 0.64.0 (2025-09-26)

Full Changelog: [sdk-v0.63.1...sdk-v0.64.0](https://github.com/anthropics/anthropic-sdk-typescript/compare/sdk-v0.63.1...sdk-v0.64.0)

### Features

* **toolRunner:** support custom headers ([ac6a7a3](https://github.com/anthropics/anthropic-sdk-typescript/commit/ac6a7a39335258e09238d7c970b2d45f504df816))


### Performance Improvements

* faster formatting ([32d6185](https://github.com/anthropics/anthropic-sdk-typescript/commit/32d6185b0d944d12c9c160f3055dd9d5ade44d8a))


### Chores

* **internal:** fix incremental formatting in some cases ([2bdf8ee](https://github.com/anthropics/anthropic-sdk-typescript/commit/2bdf8ee858fec58e011218ae1c9925c66bf2b982))
* **internal:** remove deprecated `compilerOptions.baseUrl` from tsconfig.json ([2817c45](https://github.com/anthropics/anthropic-sdk-typescript/commit/2817c4543abbcf10947e9ae812d88604cf812c33))

## 0.63.1 (2025-09-23)

Full Changelog: [sdk-v0.63.0...sdk-v0.63.1](https://github.com/anthropics/anthropic-sdk-typescript/compare/sdk-v0.63.0...sdk-v0.63.1)

### Bug Fixes

* **helpers/zod:** fix compat with zod 3 ([a2952e1](https://github.com/anthropics/anthropic-sdk-typescript/commit/a2952e1a64e4dfb2a03f90c9af4e816627bf85e7))


### Chores

* do not install brew dependencies in ./scripts/bootstrap by default ([115d81a](https://github.com/anthropics/anthropic-sdk-typescript/commit/115d81aef0623746220fb13c58c4ba87603a511d))
* **internal:** update CI ([dfa991a](https://github.com/anthropics/anthropic-sdk-typescript/commit/dfa991aca8f4cbbbf5af8ea32bb5be0a8dae1ace))
* **package:** lower zod peer dependency constraints ([b40cfec](https://github.com/anthropics/anthropic-sdk-typescript/commit/b40cfeca234432f9a0b1b3ddd8b90c29ff25be02))

## 0.63.0 (2025-09-17)

Full Changelog: [sdk-v0.62.0...sdk-v0.63.0](https://github.com/anthropics/anthropic-sdk-typescript/compare/sdk-v0.62.0...sdk-v0.63.0)

### Features

* **client:** add support for toolRunner helpers ([28f5837](https://github.com/anthropics/anthropic-sdk-typescript/commit/28f583739d4f15c202ecc88002cd8abc9d3aed76))


### Chores

* **internal:** fix tests ([003617d](https://github.com/anthropics/anthropic-sdk-typescript/commit/003617d1b1386bbddadb102e0e8e7922d23c1643))
* **vertex:** update model string to valid example ([7b77da0](https://github.com/anthropics/anthropic-sdk-typescript/commit/7b77da02620a886b50d984a797a74b650ea88181))

## 0.62.0 (2025-09-10)

Full Changelog: [sdk-v0.61.0...sdk-v0.62.0](https://github.com/anthropics/anthropic-sdk-typescript/compare/sdk-v0.61.0...sdk-v0.62.0)

### Features

* **api:** adds support for Documents in tool results ([5d971f9](https://github.com/anthropics/anthropic-sdk-typescript/commit/5d971f928897ff79acbd418ca9bf0dd9bc6e16a4))
* **api:** adds support for web_fetch_20250910 tool ([c663898](https://github.com/anthropics/anthropic-sdk-typescript/commit/c663898d51f0e82b418e61814e2937256e70bad0))

## 0.61.0 (2025-09-02)

Full Changelog: [sdk-v0.60.0...sdk-v0.61.0](https://github.com/anthropics/anthropic-sdk-typescript/compare/sdk-v0.60.0...sdk-v0.61.0)

### Features

* **client:** adds support for code-execution-2025-08-26 tool ([91dd1bb](https://github.com/anthropics/anthropic-sdk-typescript/commit/91dd1bb6ae63a2fbca28de543fadd8fc34a35e05))
* **mcp:** add code execution tool ([2f9cfba](https://github.com/anthropics/anthropic-sdk-typescript/commit/2f9cfba68f843b12aa96885bbe7332567384be22))


### Chores

* add package to package.json ([3ee3632](https://github.com/anthropics/anthropic-sdk-typescript/commit/3ee36323eb384804f24ebded6f789b818f4473dc))
* **client:** qualify global Blob ([e6bfd68](https://github.com/anthropics/anthropic-sdk-typescript/commit/e6bfd68de63ad0d4823aa1da81826fed50636d99))
* **deps:** update dependency @types/node to v20.17.58 ([e3577f1](https://github.com/anthropics/anthropic-sdk-typescript/commit/e3577f11939a4af7df07bd6697cbde1aeb0fd4b3))
* **internal:** formatting change ([c8f4029](https://github.com/anthropics/anthropic-sdk-typescript/commit/c8f4029d07da07624d319422a38266af6a17a8c7))
* **internal:** update global Error reference ([c82be0d](https://github.com/anthropics/anthropic-sdk-typescript/commit/c82be0d1700cb722243aefba3d63c0e412af85c1))
* update CI script ([92f4e99](https://github.com/anthropics/anthropic-sdk-typescript/commit/92f4e993c3565e729419d247aacab395ff8d3a16))


### Documentation

* fix default timeout comment ([#812](https://github.com/anthropics/anthropic-sdk-typescript/issues/812)) ([a59964d](https://github.com/anthropics/anthropic-sdk-typescript/commit/a59964d03726169df1991d43a634dbda77ff7997))

## 0.60.0 (2025-08-13)

Full Changelog: [sdk-v0.59.0...sdk-v0.60.0](https://github.com/anthropics/anthropic-sdk-typescript/compare/sdk-v0.59.0...sdk-v0.60.0)

### Features

* **api:** makes 1 hour TTL Cache Control generally available ([b3c97bd](https://github.com/anthropics/anthropic-sdk-typescript/commit/b3c97bddd98829c6f0a6e6b4f118820d92f1f457))
* **betas:** add context-1m-2025-08-07 ([a5f6db8](https://github.com/anthropics/anthropic-sdk-typescript/commit/a5f6db8dc645a64896ac2835b2fd7d3d3754121e))


### Chores

* deprecate older claude-3-5 sonnet models ([#488](https://github.com/anthropics/anthropic-sdk-typescript/issues/488)) ([4fc9f76](https://github.com/anthropics/anthropic-sdk-typescript/commit/4fc9f7638058cff5890f4a989df41726a2abb798))
* **internal:** update comment in script ([8157062](https://github.com/anthropics/anthropic-sdk-typescript/commit/81570622d168226e75275af72c7ebf9d81945df7))
* **internal:** update test skipping reason ([4ea623a](https://github.com/anthropics/anthropic-sdk-typescript/commit/4ea623a734493c9c333832d703cc80cb1a290831))
* update @stainless-api/prism-cli to v5.15.0 ([43616bd](https://github.com/anthropics/anthropic-sdk-typescript/commit/43616bddad0d832e27fc2506c14a51337d09673f))


### Documentation

* **readme:** clarify beta feature usage ([3196064](https://github.com/anthropics/anthropic-sdk-typescript/commit/3196064705a952845893d0d9cb677be0f1516f62))

## 0.59.0 (2025-08-08)

Full Changelog: [sdk-v0.58.0...sdk-v0.59.0](https://github.com/anthropics/anthropic-sdk-typescript/compare/sdk-v0.58.0...sdk-v0.59.0)

### Features

* **api:** search result content blocks ([f372c0d](https://github.com/anthropics/anthropic-sdk-typescript/commit/f372c0dc7e3ecd6376de657431c2a3053be7bc84))


### Chores

* **internal:** move publish config ([5c1689e](https://github.com/anthropics/anthropic-sdk-typescript/commit/5c1689e277b9b7313a3c21217acea09bbe6da6e8))

## 0.58.0 (2025-08-05)

Full Changelog: [sdk-v0.57.0...sdk-v0.58.0](https://github.com/anthropics/anthropic-sdk-typescript/compare/sdk-v0.57.0...sdk-v0.58.0)

### Features

* **api:** add claude-opus-4-1-20250805 ([08c61db](https://github.com/anthropics/anthropic-sdk-typescript/commit/08c61dbcb1f7e7fa6889d4578b38717586bfec20))
* **api:** adds support for text_editor_20250728 tool ([ca57d74](https://github.com/anthropics/anthropic-sdk-typescript/commit/ca57d7444db6512880786aec7cc11c32522e86f0))
* **api:** removed older deprecated models ([352a5fd](https://github.com/anthropics/anthropic-sdk-typescript/commit/352a5fd17372ac37277a2f001122973537579968))
* update streaming error message to say 'required' not 'recommended' ([ffac3e0](https://github.com/anthropics/anthropic-sdk-typescript/commit/ffac3e0dd9162c88a98102c204aea08a9c9a60e7))
* update streaming error message to say 'required' not 'recommended' ([82a9ae5](https://github.com/anthropics/anthropic-sdk-typescript/commit/82a9ae5835c3dde1f061fc4147e5c06dbf546ef2))
* **vertex:** support global endpoint ([#449](https://github.com/anthropics/anthropic-sdk-typescript/issues/449)) ([1c42030](https://github.com/anthropics/anthropic-sdk-typescript/commit/1c420301c4a1e9a2bfacf45067eb5473a7cdb53c))


### Bug Fixes

* **internal/bootstrap:** install dependencies for all packages ([d3734f9](https://github.com/anthropics/anthropic-sdk-typescript/commit/d3734f98ebecaee5d37206794bc35fcac9c8b3ec))
* **internal/bootstrap:** only build main package ([82428c7](https://github.com/anthropics/anthropic-sdk-typescript/commit/82428c728c9cd164d43087a8d3c055b3aa8a14d3))
* **internal/bootstrap:** run build before installing other packages ([301f504](https://github.com/anthropics/anthropic-sdk-typescript/commit/301f50444bdb28a68c6dd8e012422a7267617e80))
* **internal/test:** use jest directly ([dab423b](https://github.com/anthropics/anthropic-sdk-typescript/commit/dab423bc7fe5be2c97ba311c4fc38532a2bdf293))


### Chores

* **client:** add TextEditor_20250429 tool ([bcb557d](https://github.com/anthropics/anthropic-sdk-typescript/commit/bcb557d23e13e6ea73020bf1247447a54b317653))
* **internal:** remove redundant imports config ([555769d](https://github.com/anthropics/anthropic-sdk-typescript/commit/555769da822dc3b105b96d1481108b9b62666c99))
* **internal:** version bump ([eb97e85](https://github.com/anthropics/anthropic-sdk-typescript/commit/eb97e8577279fb150582297d2a0924a297185c3c))

## 0.57.0 (2025-07-21)

Full Changelog: [sdk-v0.56.0...sdk-v0.57.0](https://github.com/anthropics/anthropic-sdk-typescript/compare/sdk-v0.56.0...sdk-v0.57.0)

### Features

* **bedrock:** better edge runtime support ([#462](https://github.com/anthropics/anthropic-sdk-typescript/issues/462)) ([5f8d1bb](https://github.com/anthropics/anthropic-sdk-typescript/commit/5f8d1bb6a1e7a71acf7a89a090bb2296c050e1d2))
* **client:** add breaking change detection to CI ([04332aa](https://github.com/anthropics/anthropic-sdk-typescript/commit/04332aa52c371a2c3126c8c188e9855898017772))


### Bug Fixes

* **bedrock:** fix lint errors ([aa40e9c](https://github.com/anthropics/anthropic-sdk-typescript/commit/aa40e9c6987a23ca964683a72fb89c9f570528bd))
* **internal:** fix type error for fromSSEResponse call ([2405664](https://github.com/anthropics/anthropic-sdk-typescript/commit/2405664427fb313a785ee6fb7d5e357388dcf5d7))
* **vertex:** fix lint errors ([7772f78](https://github.com/anthropics/anthropic-sdk-typescript/commit/7772f78a34dbfcf5c6fc1e149e4d851de9e722f8))


### Chores

* make some internal functions async ([9cc6c55](https://github.com/anthropics/anthropic-sdk-typescript/commit/9cc6c55713308f91f56e5f9c4c02966b421cee7f))
* **ts:** reorder package.json imports ([e02b0a1](https://github.com/anthropics/anthropic-sdk-typescript/commit/e02b0a1e8c58499e7881f17688a75c0e8c405985))

## 0.56.0 (2025-07-03)

Full Changelog: [sdk-v0.55.1...sdk-v0.56.0](https://github.com/anthropics/anthropic-sdk-typescript/compare/sdk-v0.55.1...sdk-v0.56.0)

### Features

* **api:** add support for Search Result Content Blocks ([2910b28](https://github.com/anthropics/anthropic-sdk-typescript/commit/2910b280ef8ab8888dbad59e2ab97c63565879cb))
* **tests:** add fixture-based streaming tests and improve test coverage ([00424bc](https://github.com/anthropics/anthropic-sdk-typescript/commit/00424bc033895c20f2f73d9311c85dabfe0e9a9f))
* **vertex:** add AuthClient interface support for improved auth flexibility ([b6f86e2](https://github.com/anthropics/anthropic-sdk-typescript/commit/b6f86e29396f5521eeaae43d43084a76e3e518fe))


### Bug Fixes

* avoid console usage ([e5ab01d](https://github.com/anthropics/anthropic-sdk-typescript/commit/e5ab01dd3f0a9a9904b000f4599a05f4200e1f67))
* **bedrock:** fix bedrock logger ([f183bc9](https://github.com/anthropics/anthropic-sdk-typescript/commit/f183bc97bc5a83b0e00053740caa387a1c98c322))


### Chores

* add docs to RequestOptions type ([38cb967](https://github.com/anthropics/anthropic-sdk-typescript/commit/38cb9676c929e86a1048bd086c5c26129aeea46d))
* **api:** update BetaCitationSearchResultLocation ([760be6b](https://github.com/anthropics/anthropic-sdk-typescript/commit/760be6be14ae6b10004841aa97db2b3871ac15aa))


### Documentation

* model in examples ([9385376](https://github.com/anthropics/anthropic-sdk-typescript/commit/9385376d8352040bccf9563ab985438b55dbbdae))
* more beta updates ([7d8b8ac](https://github.com/anthropics/anthropic-sdk-typescript/commit/7d8b8ac2f219c0a64beeecfdd4f2be90c5786201))
* update model in readme ([b1799f7](https://github.com/anthropics/anthropic-sdk-typescript/commit/b1799f7efa15938ecc00e2a65d90ecb03da9dda0))
* update models and non-beta batches ([5305cdb](https://github.com/anthropics/anthropic-sdk-typescript/commit/5305cdbd65e6b1b7b8c460c1cea845b23fddc770))

## 0.55.1 (2025-06-30)

Full Changelog: [sdk-v0.55.0...sdk-v0.55.1](https://github.com/anthropics/anthropic-sdk-typescript/compare/sdk-v0.55.0...sdk-v0.55.1)

### Bug Fixes

* **ci:** release-doctor — report correct token name ([5fa2ebf](https://github.com/anthropics/anthropic-sdk-typescript/commit/5fa2ebfd2c13ddfb7811160da795d0935161d7d7))
* **client:** get fetchOptions type more reliably ([60673ab](https://github.com/anthropics/anthropic-sdk-typescript/commit/60673abd8ca59ec0491a205ae259cc36cb640a22))
* **client:** use proxy in bedrock when requesting credentials from AWS ([8cfd227](https://github.com/anthropics/anthropic-sdk-typescript/commit/8cfd227dd82686101ea54d5d32a0c1d6ad04d336))


### Chores

* **ci:** only run for pushes and fork pull requests ([3d1c911](https://github.com/anthropics/anthropic-sdk-typescript/commit/3d1c911d8c2cf2c9999ba1284c036edbf4f0078e))
* **client:** improve path param validation ([1638f13](https://github.com/anthropics/anthropic-sdk-typescript/commit/1638f1315b1eb836dc933e41f8d89222a4374e35))

## 0.55.0 (2025-06-24)

Full Changelog: [sdk-v0.54.0...sdk-v0.55.0](https://github.com/anthropics/anthropic-sdk-typescript/compare/sdk-v0.54.0...sdk-v0.55.0)

### Features

* **client:** add support for endpoint-specific base URLs ([9be46a8](https://github.com/anthropics/anthropic-sdk-typescript/commit/9be46a802deaab8689d1986c4e33315111ec0133))


### Bug Fixes

* **client:** explicitly copy fetch in withOptions ([3a5909b](https://github.com/anthropics/anthropic-sdk-typescript/commit/3a5909bae831701d2124783ec141ddda527daf30))
* **internal:** resolve conflict ([acfff05](https://github.com/anthropics/anthropic-sdk-typescript/commit/acfff053f3638700d14e51ff1f180d7a476ecc20))
* publish script — handle NPM errors correctly ([c4a6666](https://github.com/anthropics/anthropic-sdk-typescript/commit/c4a66664f0b36cfae88bd4f788f58d6a61045862))
* **stream:** avoid event listener leak ([eb272af](https://github.com/anthropics/anthropic-sdk-typescript/commit/eb272af39becf87549859f7257ec272facf590b2))


### Chores

* **ci:** enable for pull requests ([8505818](https://github.com/anthropics/anthropic-sdk-typescript/commit/85058186ac5bd044046a6bf60bf27405923b193a))
* **client:** refactor imports ([d5dff04](https://github.com/anthropics/anthropic-sdk-typescript/commit/d5dff0418054494f170359735e0ceba8b0283abf))
* **internal:** add pure annotations, make base APIResource abstract ([183d39c](https://github.com/anthropics/anthropic-sdk-typescript/commit/183d39cb7880a7d6d22015ca32de539b3594bae3))
* **readme:** update badges ([147f321](https://github.com/anthropics/anthropic-sdk-typescript/commit/147f3211972fd2d28c777fd3feea37b6db8ab621))
* **readme:** use better example snippet for undocumented params ([5beafd5](https://github.com/anthropics/anthropic-sdk-typescript/commit/5beafd5f5c0488c051a1fd7a32d7eea976bf671d))

## 0.54.0 (2025-06-11)

Full Changelog: [sdk-v0.53.0...sdk-v0.54.0](https://github.com/anthropics/anthropic-sdk-typescript/compare/sdk-v0.53.0...sdk-v0.54.0)

### Features

* **api:** api update ([e923aa1](https://github.com/anthropics/anthropic-sdk-typescript/commit/e923aa1b48b1739def4d5d97756678979b4c01a3))
* **api:** api update ([4877181](https://github.com/anthropics/anthropic-sdk-typescript/commit/4877181c118ebcf1b5d98ca4bfd26acf5dbdedab))
* **api:** manual updates ([99b0111](https://github.com/anthropics/anthropic-sdk-typescript/commit/99b0111ec289eb4454c1290f80600d653a5a9c30))
* **client:** add support for fine-grained-tool-streaming-2025-05-14 ([6b35dd9](https://github.com/anthropics/anthropic-sdk-typescript/commit/6b35dd968b47e6ed486ed6d0a7b8d29cf1928aaf))


### Bug Fixes

* **client:** deprecate BetaBase64PDFBlock in favor of BetaRequestDocumentBlock ([7fa10db](https://github.com/anthropics/anthropic-sdk-typescript/commit/7fa10db38d56f8839be3a3197b77a4c8f24fa42a))
* **client:** improve error message in parsing JSON ([7c0cb84](https://github.com/anthropics/anthropic-sdk-typescript/commit/7c0cb8414473ffff3939f105d1bdb92b7d02ab5e))
* **internal:** revert unintentional changes ([28dccec](https://github.com/anthropics/anthropic-sdk-typescript/commit/28dccec451d0426e7a0afe6de1122e5fddb057f5))


### Chores

* avoid type error in certain environments ([48c1a41](https://github.com/anthropics/anthropic-sdk-typescript/commit/48c1a4143bf2a6cae73007532e8292922a0b4fb8))
* **tests:** add testing for invalid json raising ([52260c1](https://github.com/anthropics/anthropic-sdk-typescript/commit/52260c196ab91be10354770362b0e2191607337b))

## 0.53.0 (2025-06-04)

Full Changelog: [sdk-v0.52.0...sdk-v0.53.0](https://github.com/anthropics/anthropic-sdk-typescript/compare/sdk-v0.52.0...sdk-v0.53.0)

### Features

* **client:** add support for new text_editor_20250429 tool ([e49ebfb](https://github.com/anthropics/anthropic-sdk-typescript/commit/e49ebfb23729c5554796a2ef6b19869d2fb8854e))


### Bug Fixes

* **client:** correctly track input from server_tool_use input deltas ([4a14253](https://github.com/anthropics/anthropic-sdk-typescript/commit/4a142533c0e56b6cca120b15dc78779000496bc2))
* **client:** fix link to streaming responses docs ([2ad98be](https://github.com/anthropics/anthropic-sdk-typescript/commit/2ad98be9088517715571438ef0cd577f428b50a4))
* compat with more runtimes ([3c70ae3](https://github.com/anthropics/anthropic-sdk-typescript/commit/3c70ae35411566ae39428d1b0583fd9fe1b4f2a6))


### Chores

* adjust eslint.config.mjs ignore pattern ([ab404cf](https://github.com/anthropics/anthropic-sdk-typescript/commit/ab404cfddd74d6203acfb63c8e56c6727ab9ec9a))
* **ci:** fix release workflow ([7e2e566](https://github.com/anthropics/anthropic-sdk-typescript/commit/7e2e5666b65168e926d32500a73f849e9d61fb17))
* **deps:** bump eslint-plugin-prettier ([8f973c4](https://github.com/anthropics/anthropic-sdk-typescript/commit/8f973c428734fe37710f46cbbcb2c79a046246d9))
* **docs:** use top-level-await in example snippets ([b4a60ee](https://github.com/anthropics/anthropic-sdk-typescript/commit/b4a60ee8a6912d7cfb68849b6369124260da69ed))
* **examples:** show how to pass an authorization token to an MCP server ([340461b](https://github.com/anthropics/anthropic-sdk-typescript/commit/340461b39d9e27e281affda7ff9359c04bde3878))
* improve publish-npm script --latest tag logic ([4a7bdc0](https://github.com/anthropics/anthropic-sdk-typescript/commit/4a7bdc07f5bbc0da266daaa163319665400318c9))
* **internal:** codegen related update ([345af47](https://github.com/anthropics/anthropic-sdk-typescript/commit/345af474e599d8083aa473d043061ed64d9bd284))
* **internal:** codegen related update ([6d924ef](https://github.com/anthropics/anthropic-sdk-typescript/commit/6d924efc8669b6cdadf4bb23612ca08afa3c7885))
* **internal:** fix readablestream types in node 20 ([b68745b](https://github.com/anthropics/anthropic-sdk-typescript/commit/b68745b6a98aa0f12b9ce2e97d24a0cbed47758e))
* **internal:** fix release workflows ([a8da56f](https://github.com/anthropics/anthropic-sdk-typescript/commit/a8da56f2ce042804925ec882cbdbe2ba1d66a183))


### Documentation

* **pagination:** improve naming ([8e62803](https://github.com/anthropics/anthropic-sdk-typescript/commit/8e62803aca24e182bf2202b1ea8ae9c6e3061883))

## 0.52.0 (2025-05-22)

Full Changelog: [sdk-v0.51.0...sdk-v0.52.0](https://github.com/anthropics/anthropic-sdk-typescript/compare/sdk-v0.51.0...sdk-v0.52.0)

### Features

* **api:** add claude 4 models, files API, code execution tool, MCP connector and more ([769f9da](https://github.com/anthropics/anthropic-sdk-typescript/commit/769f9da91cf4480d1e4aa4bb488d6d9cc2471985))


### Chores

* **internal:** codegen related update ([2ed236d](https://github.com/anthropics/anthropic-sdk-typescript/commit/2ed236ddb9977a91289c4799692a583f460ce8b6))
* **internal:** version bump ([8ebaf61](https://github.com/anthropics/anthropic-sdk-typescript/commit/8ebaf616d2e5c6aebc153f19a403dde41ab5a9f1))

## 0.51.0 (2025-05-15)

Full Changelog: [sdk-v0.50.4...sdk-v0.51.0](https://github.com/anthropics/anthropic-sdk-typescript/compare/sdk-v0.50.4...sdk-v0.51.0)

### Features

* **bedrock:** support skipAuth on Bedrock client to bypass local auth requirements ([b661c5f](https://github.com/anthropics/anthropic-sdk-typescript/commit/b661c5fe4d93fa749de5b7cbbce98dc224a68adc))


### Bug Fixes

* **bedrock:** support model names with slashes ([cb5fa8a](https://github.com/anthropics/anthropic-sdk-typescript/commit/cb5fa8a8f55ed12382aeb5f09110b0d5fefc46bb))


### Chores

* **package:** remove engines ([f0378ec](https://github.com/anthropics/anthropic-sdk-typescript/commit/f0378ec0be0cac0b165d169a05548692f8ef3b69))

## 0.50.4 (2025-05-12)

Full Changelog: [sdk-v0.50.3...sdk-v0.50.4](https://github.com/anthropics/anthropic-sdk-typescript/compare/sdk-v0.50.3...sdk-v0.50.4)

### Bug Fixes

* **stream:** correctly accumulate usage ([c55b4f0](https://github.com/anthropics/anthropic-sdk-typescript/commit/c55b4f01cdd545faf93d6f463caef6f6c5839f07))

## 0.50.3 (2025-05-09)

Full Changelog: [sdk-v0.50.2...sdk-v0.50.3](https://github.com/anthropics/anthropic-sdk-typescript/compare/sdk-v0.50.2...sdk-v0.50.3)

### Bug Fixes

* **client:** always overwrite when merging headers ([657912a](https://github.com/anthropics/anthropic-sdk-typescript/commit/657912ad66f86e878291a4cab5436844efbb633b))
* **client:** always overwrite when merging headers ([bf70c9f](https://github.com/anthropics/anthropic-sdk-typescript/commit/bf70c9f6c8031616cb3927d86272dbcce2158b4e))

## 0.50.2 (2025-05-09)

Full Changelog: [sdk-v0.50.1...sdk-v0.50.2](https://github.com/anthropics/anthropic-sdk-typescript/compare/sdk-v0.50.1...sdk-v0.50.2)

### Bug Fixes

* **ci:** bump publish workflow to node 20 ([306a081](https://github.com/anthropics/anthropic-sdk-typescript/commit/306a0816c3fe383ae8ac78a43ebb57927597417e))


### Chores

* **internal:** minor sync ([d89476f](https://github.com/anthropics/anthropic-sdk-typescript/commit/d89476ffacccdf1c30c03bbfac8ae3280a4e8d08))
* sync repo ([508e385](https://github.com/anthropics/anthropic-sdk-typescript/commit/508e38511c13ba8842065d0dafbc7f462abe0322))


### Documentation

* update readme ([ef0c60a](https://github.com/anthropics/anthropic-sdk-typescript/commit/ef0c60afc9ebc690c6179466a22d3e26c77f71db))

## 0.50.1 (2025-05-09)

Full Changelog: [sdk-v0.50.0...sdk-v0.50.1](https://github.com/anthropics/anthropic-sdk-typescript/compare/sdk-v0.50.0...sdk-v0.50.1)

## 0.50.0 (2025-05-09)

Full Changelog: [sdk-v0.41.0...sdk-v0.50.0](https://github.com/anthropics/anthropic-sdk-typescript/compare/sdk-v0.41.0...sdk-v0.42.0)

### Features

* **api:** adds web search capabilities to the Claude API ([b36623f](https://github.com/anthropics/anthropic-sdk-typescript/commit/b36623f33134e937ba8fc7585ab5fab3b31203ed))
* **api:** manual updates ([80d5daa](https://github.com/anthropics/anthropic-sdk-typescript/commit/80d5daaff943536fbf300f5f19d7c9922294e837))
* **api:** manual updates ([3124e2b](https://github.com/anthropics/anthropic-sdk-typescript/commit/3124e2b5fc5d279403f409168186cb08de3b0d13))
* **client:** add withOptions helper ([caab783](https://github.com/anthropics/anthropic-sdk-typescript/commit/caab78382741526d50e0c6d3a3e2834ac889fbd7))


### Bug Fixes

* **bedrock,vertex:** update to new SDK version ([cb620bb](https://github.com/anthropics/anthropic-sdk-typescript/commit/cb620bbb60e64f27168f74db7a48ad8c2d5f953e))
* **client:** send all configured auth headers ([3961628](https://github.com/anthropics/anthropic-sdk-typescript/commit/3961628811d807cc967b9f0f781e55415b578f5d))
* **internal:** fix file uploads in node 18 jest ([1071b34](https://github.com/anthropics/anthropic-sdk-typescript/commit/1071b342d56a81d375f2b373c649843f800a3ad5))
* **mcp:** remove unused tools.ts ([4c4d763](https://github.com/anthropics/anthropic-sdk-typescript/commit/4c4d7635bf6c6ef3fd810adefb3a290ad0f59576))
* **messages:** updates for server tools ([c2709b2](https://github.com/anthropics/anthropic-sdk-typescript/commit/c2709b27b17a5a80daf399b7bfca41b953706d51))
* update old links ([f33a68a](https://github.com/anthropics/anthropic-sdk-typescript/commit/f33a68abddd29ef8f8fe1a334d7dcd259595c4cb))
* **vertex,bedrock:** correct build script ([df895a7](https://github.com/anthropics/anthropic-sdk-typescript/commit/df895a7d7cbd51422343fca95ab9f1d58918b2a1))


### Chores

* **bedrock:** add `skipAuth` option to allow users to let authorization be handled elsewhere ([ee58772](https://github.com/anthropics/anthropic-sdk-typescript/commit/ee587723718109797efa80b020076c43a300f1b9))
* **bedrock:** bump [@aws-sdk](https://github.com/aws-sdk) dependencies ([ff925db](https://github.com/anthropics/anthropic-sdk-typescript/commit/ff925db987a66950c997ec50b9c55e67152d1945))
* **bedrock:** bump @aws-sdk/credential-providers ([9f611d6](https://github.com/anthropics/anthropic-sdk-typescript/commit/9f611d6ba8c6b3de02c3183e4f2f42d1540525f0))
* **ci:** add timeout thresholds for CI jobs ([385f900](https://github.com/anthropics/anthropic-sdk-typescript/commit/385f900ae36892a8c65e2568faf46ce7bb011206))
* **ci:** only use depot for staging repos ([1f05880](https://github.com/anthropics/anthropic-sdk-typescript/commit/1f058806ccd549aa99194fc8b808ab21c7655bcf))
* **ci:** run on more branches and use depot runners ([7176150](https://github.com/anthropics/anthropic-sdk-typescript/commit/7176150915334f06ac2ee3ed854ddf6752c1e113))
* **client:** drop support for EOL node versions ([ffbb2da](https://github.com/anthropics/anthropic-sdk-typescript/commit/ffbb2dac2b9e3b82c57d043dfb279ab95948cbc0))
* **client:** minor internal fixes ([595678f](https://github.com/anthropics/anthropic-sdk-typescript/commit/595678f2b8588f20d7ca3d9219878a4d72c56c7d))
* **internal:** codegen related update ([a6ae129](https://github.com/anthropics/anthropic-sdk-typescript/commit/a6ae12953f6f841d4585a8cf8cf03fa24f17d57c))
* **internal:** fix format script ([9ce30ba](https://github.com/anthropics/anthropic-sdk-typescript/commit/9ce30ba225a37feb50c0089164bbec830ab18a1c))
* **internal:** formatting fixes ([7bd4594](https://github.com/anthropics/anthropic-sdk-typescript/commit/7bd45941a46703db869161fd0585cd209efc782c))
* **internal:** improve index signature formatting ([7dc3e19](https://github.com/anthropics/anthropic-sdk-typescript/commit/7dc3e190c854623c030d20530cef2f16798dae50))
* **internal:** improve node 18 shims ([c6780dd](https://github.com/anthropics/anthropic-sdk-typescript/commit/c6780ddc12282ae1e6796825c713bacf5a50812c))
* **internal:** reduce CI branch coverage ([464431d](https://github.com/anthropics/anthropic-sdk-typescript/commit/464431d1e57954812b10baa04d12795f4cba6b76))
* **internal:** refactor utils ([b3dee57](https://github.com/anthropics/anthropic-sdk-typescript/commit/b3dee573e69afe41d1c588e732780b5d370980dd))
* **internal:** share typescript helpers ([74187db](https://github.com/anthropics/anthropic-sdk-typescript/commit/74187dbc73585c68aa6ae0f05bcba6053d257434))
* **internal:** upload builds and expand CI branch coverage ([bbda5d3](https://github.com/anthropics/anthropic-sdk-typescript/commit/bbda5d3ccd5c10abbd0727c33c9d63bd366ef557))
* **perf:** faster base64 decoding ([975795a](https://github.com/anthropics/anthropic-sdk-typescript/commit/975795a61b3067396035621638feb631a7e44dbc))
* **tests:** improve enum examples ([66cf6d4](https://github.com/anthropics/anthropic-sdk-typescript/commit/66cf6d4d460f93c728aeee069af4f134b853b7d7))


### Documentation

* **readme:** fix typo ([6f8fce9](https://github.com/anthropics/anthropic-sdk-typescript/commit/6f8fce9cf7a921b0fc7a5cf0aada0ce130667082))

## 0.41.0 (2025-05-07)

Full Changelog: [sdk-v0.40.1...sdk-v0.41.0](https://github.com/anthropics/anthropic-sdk-typescript/compare/sdk-v0.40.1...sdk-v0.41.0)

### Features

* **api:** adds web search capabilities to the Claude API ([fae7e52](https://github.com/anthropics/anthropic-sdk-typescript/commit/fae7e521568d9659e376d13c4e4a6c320b13b1d4))


### Chores

* **ci:** bump node version for release workflows ([3502747](https://github.com/anthropics/anthropic-sdk-typescript/commit/350274792ed3d9b7ea237ee60876883373344016))


### Documentation

* add examples to tsdocs ([19a9285](https://github.com/anthropics/anthropic-sdk-typescript/commit/19a928512b1616f2cac9c82f02e7bd9a158dab95))
* **readme:** fix typo ([735574e](https://github.com/anthropics/anthropic-sdk-typescript/commit/735574e23b7956cbfd0c05d0374079391d5d4e96))

## 0.40.1 (2025-04-28)

Full Changelog: [sdk-v0.40.0...sdk-v0.40.1](https://github.com/anthropics/anthropic-sdk-typescript/compare/sdk-v0.40.0...sdk-v0.40.1)

### Chores

* **bedrock:** bump [@aws-sdk](https://github.com/aws-sdk) dependencies ([6440e1d](https://github.com/anthropics/anthropic-sdk-typescript/commit/6440e1db992779aeead231b420a55002ec0991d1))

## 0.40.0 (2025-04-25)

Full Changelog: [sdk-v0.39.0...sdk-v0.40.0](https://github.com/anthropics/anthropic-sdk-typescript/compare/sdk-v0.39.0...sdk-v0.40.0)

### Features

* add SKIP_BREW env var to ./scripts/bootstrap ([#710](https://github.com/anthropics/anthropic-sdk-typescript/issues/710)) ([1b8376a](https://github.com/anthropics/anthropic-sdk-typescript/commit/1b8376aac5475e1bb6b5f79c7c5684ab77908c1f))
* **api:** extract ContentBlockDelta events into their own schemas ([#732](https://github.com/anthropics/anthropic-sdk-typescript/issues/732)) ([fd0ec83](https://github.com/anthropics/anthropic-sdk-typescript/commit/fd0ec836ab9244c05b913a68224f806b4ac8da60))
* **api:** manual updates ([39b64c9](https://github.com/anthropics/anthropic-sdk-typescript/commit/39b64c96679efa08e9220c6c3ecff297c6aa8b7c))
* **api:** manual updates ([771e05b](https://github.com/anthropics/anthropic-sdk-typescript/commit/771e05b24690dbda1d2118f10fd19304db4f0826))
* **api:** manual updates ([ca6dbd6](https://github.com/anthropics/anthropic-sdk-typescript/commit/ca6dbd6b1588b94da6d1763cb52f54cc42aacaa1))
* **api:** manual updates ([14df8cc](https://github.com/anthropics/anthropic-sdk-typescript/commit/14df8cce890993e7056dfe5432f86b53faf7a044))
* **client:** accept RFC6838 JSON content types ([#713](https://github.com/anthropics/anthropic-sdk-typescript/issues/713)) ([fc32787](https://github.com/anthropics/anthropic-sdk-typescript/commit/fc3278702b3d27f792006e9710432f612e856af1))
* **mcp:** allow opt-in mcp resources and endpoints ([#720](https://github.com/anthropics/anthropic-sdk-typescript/issues/720)) ([9f3a54e](https://github.com/anthropics/anthropic-sdk-typescript/commit/9f3a54e868feb78e63a4593aae3b7fffc4ce588f))


### Bug Fixes

* **api:** improve type resolution when importing as a package ([#738](https://github.com/anthropics/anthropic-sdk-typescript/issues/738)) ([8992ed4](https://github.com/anthropics/anthropic-sdk-typescript/commit/8992ed4b8fa3ce7216c0d8414b79ad71adefdf42))
* avoid type error in certain environments ([#723](https://github.com/anthropics/anthropic-sdk-typescript/issues/723)) ([208fdaf](https://github.com/anthropics/anthropic-sdk-typescript/commit/208fdaf0e00ab4cb12c0172cda870f3f1e13098c))
* **client:** deduplicate stop reason type ([#726](https://github.com/anthropics/anthropic-sdk-typescript/issues/726)) ([2d7cef1](https://github.com/anthropics/anthropic-sdk-typescript/commit/2d7cef14ecdb0501deac02ca270b355ffa5275f2))
* **client:** send `X-Stainless-Timeout` in seconds ([#733](https://github.com/anthropics/anthropic-sdk-typescript/issues/733)) ([cae4f77](https://github.com/anthropics/anthropic-sdk-typescript/commit/cae4f77474a84d2ce81b890dfb39d3b28c8b5834))
* **client:** send all configured auth headers ([#742](https://github.com/anthropics/anthropic-sdk-typescript/issues/742)) ([86708b4](https://github.com/anthropics/anthropic-sdk-typescript/commit/86708b496558fe52d46bd6a77f705273fad374b1))
* **exports:** ensure resource imports don't require /index ([#717](https://github.com/anthropics/anthropic-sdk-typescript/issues/717)) ([56b2a80](https://github.com/anthropics/anthropic-sdk-typescript/commit/56b2a80145999256d4c075cf48be891df7832aad))
* **internal:** work around https://github.com/vercel/next.js/issues/76881 ([#727](https://github.com/anthropics/anthropic-sdk-typescript/issues/727)) ([36ea0ef](https://github.com/anthropics/anthropic-sdk-typescript/commit/36ea0efd017d48931b3954034744234aec084a42))
* **mcp:** remove unused tools.ts ([#740](https://github.com/anthropics/anthropic-sdk-typescript/issues/740)) ([26793e7](https://github.com/anthropics/anthropic-sdk-typescript/commit/26793e7fe5a7c03d5adac69564a588e5a030c01c))
* remove duplicate exports ([2df4cdd](https://github.com/anthropics/anthropic-sdk-typescript/commit/2df4cdd6f3a4f35a858fde57ce6327c50d3319d8))


### Chores

* add hash of OpenAPI spec/config inputs to .stats.yml ([#725](https://github.com/anthropics/anthropic-sdk-typescript/issues/725)) ([271be7d](https://github.com/anthropics/anthropic-sdk-typescript/commit/271be7d6d3cc615df3c8c48d4e1fb907d286df62))
* **bedrock:** bump @aws-sdk/credential-providers ([a4d88d7](https://github.com/anthropics/anthropic-sdk-typescript/commit/a4d88d7807e2cf1a0836dc05d9deff5bfc0c665f))
* **ci:** add timeout thresholds for CI jobs ([1080c70](https://github.com/anthropics/anthropic-sdk-typescript/commit/1080c704f2e6c08d396aec7e3782c86c705cfe49))
* **ci:** only use depot for staging repos ([359dafa](https://github.com/anthropics/anthropic-sdk-typescript/commit/359dafae718f626d1b0883fb40c0df3421d5939c))
* **ci:** run on more branches and use depot runners ([3331315](https://github.com/anthropics/anthropic-sdk-typescript/commit/333131560d0e1557e037fbc2bc7b60b74d0c3fed))
* **client:** minor internal fixes ([fcf3e35](https://github.com/anthropics/anthropic-sdk-typescript/commit/fcf3e3559692d09e5b5568a6cfa90c342bb33c60))
* **internal:** add aliases for Record and Array ([#735](https://github.com/anthropics/anthropic-sdk-typescript/issues/735)) ([e0a4bec](https://github.com/anthropics/anthropic-sdk-typescript/commit/e0a4becfdd79898b1187b50b18bb5a082e67c7cd))
* **internal:** add back release workflow ([68d54e5](https://github.com/anthropics/anthropic-sdk-typescript/commit/68d54e5540bf5cc9c9bf21c8e21a3d7225e17bba))
* **internal:** codegen related update ([#737](https://github.com/anthropics/anthropic-sdk-typescript/issues/737)) ([2a368bb](https://github.com/anthropics/anthropic-sdk-typescript/commit/2a368bbb8d13d409116881ece456af3c36998c8f))
* **internal:** fix lint ([2cf3641](https://github.com/anthropics/anthropic-sdk-typescript/commit/2cf3641681fdfc01bd8ffbb7154d2ebcb5d8a8d3))
* **internal:** import ordering changes ([#708](https://github.com/anthropics/anthropic-sdk-typescript/issues/708)) ([a5680e1](https://github.com/anthropics/anthropic-sdk-typescript/commit/a5680e1466a6ea1bed0ddc4c880dd4e342ea1350))
* **internal:** improve index signature formatting ([#739](https://github.com/anthropics/anthropic-sdk-typescript/issues/739)) ([627c5fa](https://github.com/anthropics/anthropic-sdk-typescript/commit/627c5fadfb1a0b84dd4715d96cb9234607952957))
* **internal:** reduce CI branch coverage ([6ed0bd6](https://github.com/anthropics/anthropic-sdk-typescript/commit/6ed0bd6fa8e3076ff908a1cd1cec3f110afef431))
* **internal:** remove CI condition ([#730](https://github.com/anthropics/anthropic-sdk-typescript/issues/730)) ([cc31518](https://github.com/anthropics/anthropic-sdk-typescript/commit/cc3151809070c885450f0884fb5120e0276e2d66))
* **internal:** remove extra empty newlines ([#716](https://github.com/anthropics/anthropic-sdk-typescript/issues/716)) ([4d3c024](https://github.com/anthropics/anthropic-sdk-typescript/commit/4d3c02496ee09625fbcb5da545e90faa3890a885))
* **internal:** update config ([#728](https://github.com/anthropics/anthropic-sdk-typescript/issues/728)) ([ababd80](https://github.com/anthropics/anthropic-sdk-typescript/commit/ababd809519fb31ae82395c77b997fd76a3d804e))
* **internal:** upload builds and expand CI branch coverage ([#744](https://github.com/anthropics/anthropic-sdk-typescript/issues/744)) ([0b7432a](https://github.com/anthropics/anthropic-sdk-typescript/commit/0b7432a3f1088f36ae4c45f99872d18ad9167d80))
* **tests:** improve enum examples ([#743](https://github.com/anthropics/anthropic-sdk-typescript/issues/743)) ([c1c93a7](https://github.com/anthropics/anthropic-sdk-typescript/commit/c1c93a7ecf17b4cd1956344678d325b36fafd598))

## 0.39.0 (2025-02-28)

Full Changelog: [sdk-v0.38.0...sdk-v0.39.0](https://github.com/anthropics/anthropic-sdk-typescript/compare/sdk-v0.38.0...sdk-v0.39.0)

### Features

* **api:** add support for disabling tool calls ([#701](https://github.com/anthropics/anthropic-sdk-typescript/issues/701)) ([1602b51](https://github.com/anthropics/anthropic-sdk-typescript/commit/1602b5156432d587c3fd55abb719cab98ef50928))


### Documentation

* update URLs from stainlessapi.com to stainless.com ([#699](https://github.com/anthropics/anthropic-sdk-typescript/issues/699)) ([05e33b7](https://github.com/anthropics/anthropic-sdk-typescript/commit/05e33b7f5fbcc2adacd2c3ab1d4c7806ea7d40fd))

## 0.38.0 (2025-02-27)

Full Changelog: [sdk-v0.37.0...sdk-v0.38.0](https://github.com/anthropics/anthropic-sdk-typescript/compare/sdk-v0.37.0...sdk-v0.38.0)

### Features

* **api:** add URL source blocks for images and PDFs ([#698](https://github.com/anthropics/anthropic-sdk-typescript/issues/698)) ([16e7336](https://github.com/anthropics/anthropic-sdk-typescript/commit/16e7336ca99f261ab21efabfadc927f3e3c34198))


### Chores

* **internal:** update spec ([#692](https://github.com/anthropics/anthropic-sdk-typescript/issues/692)) ([142f221](https://github.com/anthropics/anthropic-sdk-typescript/commit/142f221d364c7450f3397563f59e56f8d9a41e02))


### Documentation

* add thinking examples ([db6f761](https://github.com/anthropics/anthropic-sdk-typescript/commit/db6f761007b29b2ace293723f20728ad31b316dd))

## 0.37.0 (2025-02-24)

Full Changelog: [sdk-v0.36.3...sdk-v0.37.0](https://github.com/anthropics/anthropic-sdk-typescript/compare/sdk-v0.36.3...sdk-v0.37.0)

### Features

* **api:** add claude-3.7 + support for thinking ([ffab311](https://github.com/anthropics/anthropic-sdk-typescript/commit/ffab3113ddb042951a35d71e571727f8cce184ee))
* **client:** send `X-Stainless-Timeout` header ([#679](https://github.com/anthropics/anthropic-sdk-typescript/issues/679)) ([1172430](https://github.com/anthropics/anthropic-sdk-typescript/commit/1172430c87ba42acd2e16f4960247fe4003641a5))
* **pagination:** avoid fetching when has_more: false ([#680](https://github.com/anthropics/anthropic-sdk-typescript/issues/680)) ([d4df248](https://github.com/anthropics/anthropic-sdk-typescript/commit/d4df248ff4eafa15b5f4b21b3da69d1a710052fa))


### Bug Fixes

* **client:** fix export map for index exports ([#684](https://github.com/anthropics/anthropic-sdk-typescript/issues/684)) ([56d9c7a](https://github.com/anthropics/anthropic-sdk-typescript/commit/56d9c7ab269af132d2ac374b6b7b9e5e523e0720))
* correctly decode multi-byte characters over multiple chunks ([#681](https://github.com/anthropics/anthropic-sdk-typescript/issues/681)) ([e369e3d](https://github.com/anthropics/anthropic-sdk-typescript/commit/e369e3d650f2d761c3479935502615cab2a42b8d))
* optimize sse chunk reading off-by-one error ([#686](https://github.com/anthropics/anthropic-sdk-typescript/issues/686)) ([53669af](https://github.com/anthropics/anthropic-sdk-typescript/commit/53669af8507c503dfd109ea34896dd018fbb1fc8))


### Chores

* **api:** update openapi spec url ([#678](https://github.com/anthropics/anthropic-sdk-typescript/issues/678)) ([84401b1](https://github.com/anthropics/anthropic-sdk-typescript/commit/84401b1068a11ae241a03643d32c459d837a82c6))
* **internal:** add missing return type annotation ([#685](https://github.com/anthropics/anthropic-sdk-typescript/issues/685)) ([a8862b9](https://github.com/anthropics/anthropic-sdk-typescript/commit/a8862b9d39f688707ecf2142b002aa27a3cbd09b))
* **internal:** fix devcontainers setup ([#689](https://github.com/anthropics/anthropic-sdk-typescript/issues/689)) ([8665946](https://github.com/anthropics/anthropic-sdk-typescript/commit/8665946ded8472e892301449569aae30613175fa))
* **internal:** reorder model constants ([#676](https://github.com/anthropics/anthropic-sdk-typescript/issues/676)) ([52a2a11](https://github.com/anthropics/anthropic-sdk-typescript/commit/52a2a11467e4c117b50516104eb9b29aca86e232))
* **internal:** update models used in tests ([52a2a11](https://github.com/anthropics/anthropic-sdk-typescript/commit/52a2a11467e4c117b50516104eb9b29aca86e232))

## 0.36.3 (2025-01-27)

Full Changelog: [sdk-v0.36.2...sdk-v0.36.3](https://github.com/anthropics/anthropic-sdk-typescript/compare/sdk-v0.36.2...sdk-v0.36.3)

### Bug Fixes

* **streaming:** accumulate citations ([#675](https://github.com/anthropics/anthropic-sdk-typescript/issues/675)) ([522118f](https://github.com/anthropics/anthropic-sdk-typescript/commit/522118ffeab327e8476f12d9b9fa1f19042ed714))


### Chores

* **docs:** updates ([#673](https://github.com/anthropics/anthropic-sdk-typescript/issues/673)) ([751ecd0](https://github.com/anthropics/anthropic-sdk-typescript/commit/751ecd0d44707b21ccb390c81716937fae3d8e35))

## 0.36.2 (2025-01-23)

Full Changelog: [sdk-v0.36.1...sdk-v0.36.2](https://github.com/anthropics/anthropic-sdk-typescript/compare/sdk-v0.36.1...sdk-v0.36.2)

### Bug Fixes

* **bedrock:** update streaming util import ([255c059](https://github.com/anthropics/anthropic-sdk-typescript/commit/255c0599e333e6fae582255e3b0631538b168c69))

## 0.36.1 (2025-01-23)

Full Changelog: [sdk-v0.36.0...sdk-v0.36.1](https://github.com/anthropics/anthropic-sdk-typescript/compare/sdk-v0.36.0...sdk-v0.36.1)

### Chores

* **tests:** fix types ([9efe3ee](https://github.com/anthropics/anthropic-sdk-typescript/commit/9efe3eebf64bd762a34caf362a1cd1a0f0858f92))

## 0.36.0 (2025-01-23)

Full Changelog: [sdk-v0.35.0...sdk-v0.36.0](https://github.com/anthropics/anthropic-sdk-typescript/compare/sdk-v0.35.0...sdk-v0.36.0)

### Features

* **api:** add citations ([#668](https://github.com/anthropics/anthropic-sdk-typescript/issues/668)) ([1fef177](https://github.com/anthropics/anthropic-sdk-typescript/commit/1fef17749adbbeb243480b96c04941be29c0746c))
* **client:** support results endpoint ([#666](https://github.com/anthropics/anthropic-sdk-typescript/issues/666)) ([db5fffe](https://github.com/anthropics/anthropic-sdk-typescript/commit/db5fffeb38a99a3e9283ebf001fbf767d756162e))
* **stream:** expose `response` property as well ([b0235c7](https://github.com/anthropics/anthropic-sdk-typescript/commit/b0235c7b3ac174b3c8e670e381b4aa038e61c826))


### Chores

* **bedrock:** bump dependency on @anthropic-ai/sdk ([8745ca2](https://github.com/anthropics/anthropic-sdk-typescript/commit/8745ca2160f5af4d89e5732a44e560c5e2787aa8))
* **internal:** fix import ([628b55e](https://github.com/anthropics/anthropic-sdk-typescript/commit/628b55ef5ff8f0245287ecaea688480a0174e2e9))
* **internal:** minor restructuring ([#664](https://github.com/anthropics/anthropic-sdk-typescript/issues/664)) ([57aefa7](https://github.com/anthropics/anthropic-sdk-typescript/commit/57aefa73230d54da24d787a89adc277481986d02))
* **vertex:** bump dependency on @anthropic-ai/sdk ([a1c7fcd](https://github.com/anthropics/anthropic-sdk-typescript/commit/a1c7fcdce081f860cbb1148c3862e3303ddb8a62))

## 0.35.0 (2025-01-21)

Full Changelog: [sdk-v0.34.0...sdk-v0.35.0](https://github.com/anthropics/anthropic-sdk-typescript/compare/sdk-v0.34.0...sdk-v0.35.0)

### Features

* add beta message streaming helpers ([#655](https://github.com/anthropics/anthropic-sdk-typescript/issues/655)) ([d7b5af1](https://github.com/anthropics/anthropic-sdk-typescript/commit/d7b5af1629dbcefdb7bfdca271ab497567830227))
* **stream:** add `.withResponse()` ([#654](https://github.com/anthropics/anthropic-sdk-typescript/issues/654)) ([b54477f](https://github.com/anthropics/anthropic-sdk-typescript/commit/b54477f20c92db4c2c5ed89af5d46c36b035bf1e))
* **streaming:** add `.request_id` getter ([4572478](https://github.com/anthropics/anthropic-sdk-typescript/commit/4572478266a67e12e32ffef69817cbc495943b1d))


### Bug Fixes

* **docs:** correct results return type ([#657](https://github.com/anthropics/anthropic-sdk-typescript/issues/657)) ([4e6d031](https://github.com/anthropics/anthropic-sdk-typescript/commit/4e6d031a41625ebf9c4311638e0c149179fcae0c))
* **examples:** add token counting example ([2498e2e](https://github.com/anthropics/anthropic-sdk-typescript/commit/2498e2eaf49d66a664ed1fdcd7bbd331979cf5b2))
* send correct Accept header for certain endpoints ([#651](https://github.com/anthropics/anthropic-sdk-typescript/issues/651)) ([17ffaeb](https://github.com/anthropics/anthropic-sdk-typescript/commit/17ffaeba5af48d13b08483973b82cfe1ae79347f))
* **vertex:** add beta.messages.countTokens method ([51d3f23](https://github.com/anthropics/anthropic-sdk-typescript/commit/51d3f23a7cc1bea798cc8e4041e08114ebc3a4eb))


### Chores

* deprecate more models ([661f5f9](https://github.com/anthropics/anthropic-sdk-typescript/commit/661f5f9d9b24f3661df246dcf101dd9812b3e19e))
* **internal:** add test ([#660](https://github.com/anthropics/anthropic-sdk-typescript/issues/660)) ([3ec7d1a](https://github.com/anthropics/anthropic-sdk-typescript/commit/3ec7d1a9eea30255b24cdb16c1a26705bdfea0ac))
* **internal:** temporary revert commit ([#643](https://github.com/anthropics/anthropic-sdk-typescript/issues/643)) ([43dd43c](https://github.com/anthropics/anthropic-sdk-typescript/commit/43dd43c4c8ab69d5a60e59473af7dff5f7799048))
* **internal:** update examples ([#649](https://github.com/anthropics/anthropic-sdk-typescript/issues/649)) ([036a239](https://github.com/anthropics/anthropic-sdk-typescript/commit/036a239800fec7e6cbc439f125101d5475eae5b3))
* **types:** add `| undefined` to client options properties ([#656](https://github.com/anthropics/anthropic-sdk-typescript/issues/656)) ([d642298](https://github.com/anthropics/anthropic-sdk-typescript/commit/d642298334529ff95b9d7ac497d548a6b04dbcfb))


### Documentation

* **readme:** fix misplaced period ([#650](https://github.com/anthropics/anthropic-sdk-typescript/issues/650)) ([8754744](https://github.com/anthropics/anthropic-sdk-typescript/commit/87547448c8b4bf69a61756af1f12927f33b68680))
* **readme:** fix Request IDs example ([#659](https://github.com/anthropics/anthropic-sdk-typescript/issues/659)) ([6d3162d](https://github.com/anthropics/anthropic-sdk-typescript/commit/6d3162da1ddb964b75e575376f278468ba1ed9f5))

## 0.34.0 (2024-12-20)

Full Changelog: [sdk-v0.33.1...sdk-v0.34.0](https://github.com/anthropics/anthropic-sdk-typescript/compare/sdk-v0.33.1...sdk-v0.34.0)

### Features

* **api:** add message batch delete endpoint ([#640](https://github.com/anthropics/anthropic-sdk-typescript/issues/640)) ([54f7e1f](https://github.com/anthropics/anthropic-sdk-typescript/commit/54f7e1ffb9a2956ee27a4a715b84717aa681eb7c))


### Bug Fixes

* **client:** normalize method ([#639](https://github.com/anthropics/anthropic-sdk-typescript/issues/639)) ([384bb04](https://github.com/anthropics/anthropic-sdk-typescript/commit/384bb042dd854ed753c6bd8e25f522d0e042bfbf))


### Chores

* bump testing data uri ([#637](https://github.com/anthropics/anthropic-sdk-typescript/issues/637)) ([3f23530](https://github.com/anthropics/anthropic-sdk-typescript/commit/3f23530fb55d9fec7278967ea02600e44e9f58e2))
* **internal:** temporary revert commit ([#643](https://github.com/anthropics/anthropic-sdk-typescript/issues/643)) ([8057b1e](https://github.com/anthropics/anthropic-sdk-typescript/commit/8057b1eb67ccccee042a45f2efe53cccced15682))


### Documentation

* minor formatting changes ([#641](https://github.com/anthropics/anthropic-sdk-typescript/issues/641)) ([8b362ee](https://github.com/anthropics/anthropic-sdk-typescript/commit/8b362ee72954b31b4de920b35aed97255efa5e2e))
* **readme:** add alpha callout ([#646](https://github.com/anthropics/anthropic-sdk-typescript/issues/646)) ([640304c](https://github.com/anthropics/anthropic-sdk-typescript/commit/640304c7c7e8bc67cbf799a646169736d89ad4c8))

## 0.33.1 (2024-12-17)

Full Changelog: [sdk-v0.33.0...sdk-v0.33.1](https://github.com/anthropics/anthropic-sdk-typescript/compare/sdk-v0.33.0...sdk-v0.33.1)

### Bug Fixes

* **vertex:** remove `anthropic_version` deletion for token counting ([88221be](https://github.com/anthropics/anthropic-sdk-typescript/commit/88221be305d6e13ccf92e6e9cdb00daba45b57db))


### Chores

* **internal:** fix some typos ([#633](https://github.com/anthropics/anthropic-sdk-typescript/issues/633)) ([a0298f5](https://github.com/anthropics/anthropic-sdk-typescript/commit/a0298f5f67b8ecd25de416dbb3eada68b86befd7))

## 0.33.0 (2024-12-17)

Full Changelog: [sdk-v0.32.1...sdk-v0.33.0](https://github.com/anthropics/anthropic-sdk-typescript/compare/sdk-v0.32.1...sdk-v0.33.0)

### Features

* **api:** general availability updates ([93d1316](https://github.com/anthropics/anthropic-sdk-typescript/commit/93d13168f950b2cdfc3b7c6664205b06418fea79))
* **api:** general availability updates ([#631](https://github.com/anthropics/anthropic-sdk-typescript/issues/631)) ([b5c92e5](https://github.com/anthropics/anthropic-sdk-typescript/commit/b5c92e5b74c370ac3f9ba28e915bd54588a42be0))
* **client:** add ._request_id property to object responses ([#596](https://github.com/anthropics/anthropic-sdk-typescript/issues/596)) ([9d6d584](https://github.com/anthropics/anthropic-sdk-typescript/commit/9d6d58430a216df9888434158bf628ae4b067aba))
* **internal:** make git install file structure match npm ([#617](https://github.com/anthropics/anthropic-sdk-typescript/issues/617)) ([d3dd7d5](https://github.com/anthropics/anthropic-sdk-typescript/commit/d3dd7d5f8cad460dd18725d5c0f3c8db3f00115d))
* **vertex:** support token counting ([9e76b4d](https://github.com/anthropics/anthropic-sdk-typescript/commit/9e76b4dc22d62b1239b382bb771b69ad8cff9442))


### Bug Fixes

* **docs:** add missing await to pagination example ([#609](https://github.com/anthropics/anthropic-sdk-typescript/issues/609)) ([e303077](https://github.com/anthropics/anthropic-sdk-typescript/commit/e303077ebab73c41adee7d25375b767c3fc78998))
* **types:** remove anthropic-instant-1.2 model ([#599](https://github.com/anthropics/anthropic-sdk-typescript/issues/599)) ([e222a4d](https://github.com/anthropics/anthropic-sdk-typescript/commit/e222a4d0518aa80671c66ee2a25d87dc87a51316))


### Chores

* **api:** update spec version ([#607](https://github.com/anthropics/anthropic-sdk-typescript/issues/607)) ([ea44f9a](https://github.com/anthropics/anthropic-sdk-typescript/commit/ea44f9ac49dcc25a5dfa53880ebf61318ee90f6c))
* **api:** update spec version ([#629](https://github.com/anthropics/anthropic-sdk-typescript/issues/629)) ([a25295c](https://github.com/anthropics/anthropic-sdk-typescript/commit/a25295cd6db7b57162fdd9049eb8a3c37bb94f08))
* **bedrock,vertex:** remove unsupported countTokens method ([#597](https://github.com/anthropics/anthropic-sdk-typescript/issues/597)) ([17b7da5](https://github.com/anthropics/anthropic-sdk-typescript/commit/17b7da5ee6f35ea2bdd53a66a662871affae6341))
* **bedrock:** remove unsupported methods ([6458dc1](https://github.com/anthropics/anthropic-sdk-typescript/commit/6458dc14544c16240a6580a21a36fcf5bde594b2))
* **ci:** remove unneeded workflow ([#594](https://github.com/anthropics/anthropic-sdk-typescript/issues/594)) ([7572e48](https://github.com/anthropics/anthropic-sdk-typescript/commit/7572e48dbccb2090562399c7ff2d01503c86f445))
* **client:** drop unused devDependency ([#610](https://github.com/anthropics/anthropic-sdk-typescript/issues/610)) ([5d0d523](https://github.com/anthropics/anthropic-sdk-typescript/commit/5d0d523390d8c34cae836c423940b67defb9d2aa))
* improve browser error message ([#613](https://github.com/anthropics/anthropic-sdk-typescript/issues/613)) ([c26121e](https://github.com/anthropics/anthropic-sdk-typescript/commit/c26121e84039b7430995b6363876ea9795ba31ed))
* **internal:** bump cross-spawn to v7.0.6 ([#624](https://github.com/anthropics/anthropic-sdk-typescript/issues/624)) ([e58ba9a](https://github.com/anthropics/anthropic-sdk-typescript/commit/e58ba9a177ec5c8545fd3a3f4fd3d2e7c722f023))
* **internal:** remove unnecessary getRequestClient function ([#623](https://github.com/anthropics/anthropic-sdk-typescript/issues/623)) ([882c45f](https://github.com/anthropics/anthropic-sdk-typescript/commit/882c45f5a0bd1f4b996d59e6589a205c2111f46b))
* **internal:** update isAbsoluteURL ([#627](https://github.com/anthropics/anthropic-sdk-typescript/issues/627)) ([2528ea0](https://github.com/anthropics/anthropic-sdk-typescript/commit/2528ea0dcfc83f38e76b58eaadaa5e8c5c0b188d))
* **internal:** update spec ([#630](https://github.com/anthropics/anthropic-sdk-typescript/issues/630)) ([82cac06](https://github.com/anthropics/anthropic-sdk-typescript/commit/82cac065e2711467773c0ea62848cdf139ed5a11))
* **internal:** use reexports not destructuring ([#604](https://github.com/anthropics/anthropic-sdk-typescript/issues/604)) ([e4daff2](https://github.com/anthropics/anthropic-sdk-typescript/commit/e4daff2b6a3fb42876ebd06ed4947c88cff919d8))
* remove redundant word in comment ([#615](https://github.com/anthropics/anthropic-sdk-typescript/issues/615)) ([ef57a10](https://github.com/anthropics/anthropic-sdk-typescript/commit/ef57a103bcfc922a724a7c878f970dbd369b305e))
* **tests:** limit array example length ([#611](https://github.com/anthropics/anthropic-sdk-typescript/issues/611)) ([91dc181](https://github.com/anthropics/anthropic-sdk-typescript/commit/91dc1812db2cc9e1f4660a13106bad932518b7cf))
* **types:** nicer error class types + jsdocs ([#626](https://github.com/anthropics/anthropic-sdk-typescript/issues/626)) ([0287993](https://github.com/anthropics/anthropic-sdk-typescript/commit/0287993912ef81bd2c49603d120f49f4f979d75e))


### Documentation

* remove suggestion to use `npm` call out ([#614](https://github.com/anthropics/anthropic-sdk-typescript/issues/614)) ([6369261](https://github.com/anthropics/anthropic-sdk-typescript/commit/6369261e3597351f17b8f1a3945ca56b00eba177))
* use latest sonnet in example snippets ([#625](https://github.com/anthropics/anthropic-sdk-typescript/issues/625)) ([f70882b](https://github.com/anthropics/anthropic-sdk-typescript/commit/f70882b0e8119a414b01b9f0b85fbe1ccb06f122))

## 0.32.1 (2024-11-05)

Full Changelog: [sdk-v0.32.0...sdk-v0.32.1](https://github.com/anthropics/anthropic-sdk-typescript/compare/sdk-v0.32.0...sdk-v0.32.1)

### Bug Fixes

* **bedrock:** don't mutate request body inputs ([f83b535](https://github.com/anthropics/anthropic-sdk-typescript/commit/f83b53520262219229cecc388f95d92be83c09d5))
* **vertex:** don't mutate request body inputs ([e9a82e5](https://github.com/anthropics/anthropic-sdk-typescript/commit/e9a82e56f0d7fff956c2ebd19e103a190f8beb83))

## 0.32.0 (2024-11-04)

Full Changelog: [sdk-v0.31.0...sdk-v0.32.0](https://github.com/anthropics/anthropic-sdk-typescript/compare/sdk-v0.31.0...sdk-v0.32.0)

### Features

* **api:** add new haiku model ([#587](https://github.com/anthropics/anthropic-sdk-typescript/issues/587)) ([983b13c](https://github.com/anthropics/anthropic-sdk-typescript/commit/983b13c9e4f55b832fc4fddfd46bed89756d745e))


### Bug Fixes

* don't require deno to run build-deno ([#586](https://github.com/anthropics/anthropic-sdk-typescript/issues/586)) ([0e431d6](https://github.com/anthropics/anthropic-sdk-typescript/commit/0e431d61ec318aae09687dee0bfb922ccb8ddd15))
* **types:** add missing token-counting-2024-11-01 ([#583](https://github.com/anthropics/anthropic-sdk-typescript/issues/583)) ([13d629c](https://github.com/anthropics/anthropic-sdk-typescript/commit/13d629c9b444a32b69729df7792199556a2b95f2))


### Chores

* remove unused build-deno condition ([#585](https://github.com/anthropics/anthropic-sdk-typescript/issues/585)) ([491e8fe](https://github.com/anthropics/anthropic-sdk-typescript/commit/491e8fe28745aeb55217809f94ad4e37900f4675))

## 0.31.0 (2024-11-01)

Full Changelog: [sdk-v0.30.1...sdk-v0.31.0](https://github.com/anthropics/anthropic-sdk-typescript/compare/sdk-v0.30.1...sdk-v0.31.0)

### Features

* **api:** add message token counting & PDFs support ([#582](https://github.com/anthropics/anthropic-sdk-typescript/issues/582)) ([b593837](https://github.com/anthropics/anthropic-sdk-typescript/commit/b593837ae2d320414a26b5ec53aa6d3f30a3e6bc))


### Bug Fixes

* **countTokens:** correctly set beta header ([1680757](https://github.com/anthropics/anthropic-sdk-typescript/commit/16807572af923831e384869a0a6ccccaa8dbec84))
* **internal:** support pnpm git installs ([#579](https://github.com/anthropics/anthropic-sdk-typescript/issues/579)) ([86bb102](https://github.com/anthropics/anthropic-sdk-typescript/commit/86bb102ce33346930a8b0a553a909fcc7d964a36))
* **types:** add missing token-counting-2024-11-01 ([aff1546](https://github.com/anthropics/anthropic-sdk-typescript/commit/aff1546cd84ce50a52d17bcdcaba54e60e92955a))


### Reverts

* disable isolatedModules and change imports ([#575](https://github.com/anthropics/anthropic-sdk-typescript/issues/575)) ([2c3b176](https://github.com/anthropics/anthropic-sdk-typescript/commit/2c3b176fc551c21abef240b4fa6a98d33ca52048))


### Chores

* **internal:** update spec version ([#571](https://github.com/anthropics/anthropic-sdk-typescript/issues/571)) ([5760012](https://github.com/anthropics/anthropic-sdk-typescript/commit/576001245f0b5222cb9b17fafb8619f68d51bec3))


### Documentation

* **readme:** minor typo fixes ([#577](https://github.com/anthropics/anthropic-sdk-typescript/issues/577)) ([8412854](https://github.com/anthropics/anthropic-sdk-typescript/commit/8412854c05837cdb8b8ff898bef2a4e0dbb23cd2))


### Refactors

* enable isolatedModules and change imports ([#573](https://github.com/anthropics/anthropic-sdk-typescript/issues/573)) ([9068b4b](https://github.com/anthropics/anthropic-sdk-typescript/commit/9068b4b0a0a08a69a9330ce03418135e11aa539e))
* use type imports for type-only imports ([#580](https://github.com/anthropics/anthropic-sdk-typescript/issues/580)) ([2c8a337](https://github.com/anthropics/anthropic-sdk-typescript/commit/2c8a337033e850b7282d35b37c3ce36d5b0dabbe))

## 0.30.1 (2024-10-23)

Full Changelog: [sdk-v0.30.0...sdk-v0.30.1](https://github.com/anthropics/anthropic-sdk-typescript/compare/sdk-v0.30.0...sdk-v0.30.1)

### Bug Fixes

* **bedrock:** correct messages beta handling ([9b57586](https://github.com/anthropics/anthropic-sdk-typescript/commit/9b57586456221f8900902b8e85c7c017959c150a))
* **vertex:** correct messages beta handling ([26f21ee](https://github.com/anthropics/anthropic-sdk-typescript/commit/26f21ee5f524f4cbfb7a97d40aa62553608b1d99))


### Chores

* **internal:** bumps eslint and related dependencies ([#570](https://github.com/anthropics/anthropic-sdk-typescript/issues/570)) ([0b3ebb0](https://github.com/anthropics/anthropic-sdk-typescript/commit/0b3ebb01c07356e09f0100c235200ca91384aa6a))

## 0.30.0 (2024-10-22)

Full Changelog: [sdk-v0.29.2...sdk-v0.30.0](https://github.com/anthropics/anthropic-sdk-typescript/compare/sdk-v0.29.2...sdk-v0.30.0)

### Features

* **api:** add new model and `computer-use-2024-10-22` beta ([6981d89](https://github.com/anthropics/anthropic-sdk-typescript/commit/6981d89d3efe6ae8d35c7562527a6c81ad8ed78f))
* **bedrock:** add beta.messages.create() method ([6317592](https://github.com/anthropics/anthropic-sdk-typescript/commit/63175920a016a2ad187dd1127d263357cf6c007e))
* **vertex:** add beta.messages.create() ([22cfdba](https://github.com/anthropics/anthropic-sdk-typescript/commit/22cfdba2a3a54e916f2efcbce62990544d3e5f5f))


### Bug Fixes

* **client:** respect x-stainless-retry-count default headers ([#562](https://github.com/anthropics/anthropic-sdk-typescript/issues/562)) ([274573f](https://github.com/anthropics/anthropic-sdk-typescript/commit/274573f5bc74e382302071850dee058ea2920f0c))


### Chores

* **api:** add title ([#564](https://github.com/anthropics/anthropic-sdk-typescript/issues/564)) ([a8b7544](https://github.com/anthropics/anthropic-sdk-typescript/commit/a8b7544e56d4a1dfa1f6de530ddaa728ae52c87f))
* **internal:** update spec ([#566](https://github.com/anthropics/anthropic-sdk-typescript/issues/566)) ([5b998ea](https://github.com/anthropics/anthropic-sdk-typescript/commit/5b998eaf3216fba2283e7762faa115bd5f47a239))

## 0.29.2 (2024-10-17)

Full Changelog: [sdk-v0.29.1...sdk-v0.29.2](https://github.com/anthropics/anthropic-sdk-typescript/compare/sdk-v0.29.1...sdk-v0.29.2)

### Bug Fixes

* **types:** remove misleading betas TypedDict property for the Batch API ([#559](https://github.com/anthropics/anthropic-sdk-typescript/issues/559)) ([4de5d0a](https://github.com/anthropics/anthropic-sdk-typescript/commit/4de5d0a9d0a8733987d13dcef968146620d3b110))

## 0.29.1 (2024-10-15)

Full Changelog: [sdk-v0.29.0...sdk-v0.29.1](https://github.com/anthropics/anthropic-sdk-typescript/compare/sdk-v0.29.0...sdk-v0.29.1)

### Bug Fixes

* **beta:** merge betas param with the default value ([#556](https://github.com/anthropics/anthropic-sdk-typescript/issues/556)) ([5520bbc](https://github.com/anthropics/anthropic-sdk-typescript/commit/5520bbccaa75fbab5aa321402637c77651ae3c87))


### Chores

* **internal:** update spec URL ([#554](https://github.com/anthropics/anthropic-sdk-typescript/issues/554)) ([1fb6448](https://github.com/anthropics/anthropic-sdk-typescript/commit/1fb64489aa1b13c266692c7d14d2dd9b5350b7fc))

## 0.29.0 (2024-10-08)

Full Changelog: [sdk-v0.28.0...sdk-v0.29.0](https://github.com/anthropics/anthropic-sdk-typescript/compare/sdk-v0.28.0...sdk-v0.29.0)

### Features

* **api:** add message batches api ([4f114d5](https://github.com/anthropics/anthropic-sdk-typescript/commit/4f114d5121f5c66619c7bdd18d0aa2b7a627e3ff))


### Chores

* **internal:** move LineDecoder to a separate file ([#541](https://github.com/anthropics/anthropic-sdk-typescript/issues/541)) ([fd42469](https://github.com/anthropics/anthropic-sdk-typescript/commit/fd4246928d11347147955ca19efcd4c5b0accb10))
* **internal:** pass props through internal parser ([#549](https://github.com/anthropics/anthropic-sdk-typescript/issues/549)) ([dd71955](https://github.com/anthropics/anthropic-sdk-typescript/commit/dd7195501e0419ca1e6bafd7341b0726e8b809ab))


### Refactors

* **types:** improve metadata type names ([#547](https://github.com/anthropics/anthropic-sdk-typescript/issues/547)) ([cef499c](https://github.com/anthropics/anthropic-sdk-typescript/commit/cef499cf3b01643f7e5e3c09524f49e198b940be))
* **types:** improve metadata types ([#546](https://github.com/anthropics/anthropic-sdk-typescript/issues/546)) ([3fe538b](https://github.com/anthropics/anthropic-sdk-typescript/commit/3fe538bb8cd50e6d68cacc0846f287dc539238d3))
* **types:** improve tool type names ([#543](https://github.com/anthropics/anthropic-sdk-typescript/issues/543)) ([18dbe77](https://github.com/anthropics/anthropic-sdk-typescript/commit/18dbe7773781eb3917c9609bf490b515d75e6841))
* **types:** improve tool type names ([#544](https://github.com/anthropics/anthropic-sdk-typescript/issues/544)) ([fc2d823](https://github.com/anthropics/anthropic-sdk-typescript/commit/fc2d8230c6fb68e247743ffa82c3ba9f8b989adf))

## 0.28.0 (2024-10-04)

Full Changelog: [sdk-v0.27.3...sdk-v0.28.0](https://github.com/anthropics/anthropic-sdk-typescript/compare/sdk-v0.27.3...sdk-v0.28.0)

### Features

* **api:** support disabling parallel tool use ([#540](https://github.com/anthropics/anthropic-sdk-typescript/issues/540)) ([df0032f](https://github.com/anthropics/anthropic-sdk-typescript/commit/df0032f263884190b31a63ddcb20429372617deb))
* **client:** allow overriding retry count header ([#536](https://github.com/anthropics/anthropic-sdk-typescript/issues/536)) ([ec11f91](https://github.com/anthropics/anthropic-sdk-typescript/commit/ec11f9189e9a24f413a9d48b21a10ce88e367ac3))
* **client:** send retry count header ([#533](https://github.com/anthropics/anthropic-sdk-typescript/issues/533)) ([401b81c](https://github.com/anthropics/anthropic-sdk-typescript/commit/401b81c55c1f998dc917fc268884c162f214df20))


### Bug Fixes

* **types:** remove leftover polyfill usage ([#532](https://github.com/anthropics/anthropic-sdk-typescript/issues/532)) ([ac188b2](https://github.com/anthropics/anthropic-sdk-typescript/commit/ac188b29670d409c15e740bca26f8ef488cb7d05))


### Chores

* better object fallback behaviour for casting errors ([#503](https://github.com/anthropics/anthropic-sdk-typescript/issues/503)) ([3660e97](https://github.com/anthropics/anthropic-sdk-typescript/commit/3660e977e7127b10446b24b0a76b0133b3f666de))
* better object fallback behaviour for casting errors ([#526](https://github.com/anthropics/anthropic-sdk-typescript/issues/526)) ([4ffb2e4](https://github.com/anthropics/anthropic-sdk-typescript/commit/4ffb2e4e1f5fef3ae58d9f4c99a63e75dd459c5b))
* **internal:** add dev dependency ([#531](https://github.com/anthropics/anthropic-sdk-typescript/issues/531)) ([a9c127b](https://github.com/anthropics/anthropic-sdk-typescript/commit/a9c127b2854d0cf7efd49e7d46ff10fe52372949))


### Documentation

* improve and reference contributing documentation ([#539](https://github.com/anthropics/anthropic-sdk-typescript/issues/539)) ([cbef925](https://github.com/anthropics/anthropic-sdk-typescript/commit/cbef925519c63f09626ea7aa61ab8ba9d36bc35d))
* update CONTRIBUTING.md ([#528](https://github.com/anthropics/anthropic-sdk-typescript/issues/528)) ([2609dec](https://github.com/anthropics/anthropic-sdk-typescript/commit/2609dec770d33b828c957e431f2d03871e67e629))

## 0.27.3 (2024-09-09)

Full Changelog: [sdk-v0.27.2...sdk-v0.27.3](https://github.com/anthropics/anthropic-sdk-typescript/compare/sdk-v0.27.2...sdk-v0.27.3)

### Bug Fixes

* **streaming:** correct error message serialisation ([#524](https://github.com/anthropics/anthropic-sdk-typescript/issues/524)) ([e150fa4](https://github.com/anthropics/anthropic-sdk-typescript/commit/e150fa47d0cd4cbbe1269e3971085d4a434fc3ba))
* **uploads:** avoid making redundant memory copies ([#520](https://github.com/anthropics/anthropic-sdk-typescript/issues/520)) ([b6d2638](https://github.com/anthropics/anthropic-sdk-typescript/commit/b6d2638387612def84cebac2dedd5fbbea776d09))


### Chores

* **docs:** update browser support information ([#522](https://github.com/anthropics/anthropic-sdk-typescript/issues/522)) ([ce7aeb5](https://github.com/anthropics/anthropic-sdk-typescript/commit/ce7aeb59ccba4e4d19cb9aa88d7055fb585865ae))

## 0.27.2 (2024-09-04)

Full Changelog: [sdk-v0.27.1...sdk-v0.27.2](https://github.com/anthropics/anthropic-sdk-typescript/compare/sdk-v0.27.1...sdk-v0.27.2)

### Bug Fixes

* **client:** correct File construction from node-fetch Responses ([#518](https://github.com/anthropics/anthropic-sdk-typescript/issues/518)) ([62ae46f](https://github.com/anthropics/anthropic-sdk-typescript/commit/62ae46fb1e1b360850aafc9e935411c9b7d1c3bb))


### Chores

* **api:** deprecate claude-1 models ([53644d2](https://github.com/anthropics/anthropic-sdk-typescript/commit/53644d2690e62623afc04383cad0126f98ea37e8))
* **ci:** install deps via ./script/bootstrap ([#515](https://github.com/anthropics/anthropic-sdk-typescript/issues/515)) ([90a8da1](https://github.com/anthropics/anthropic-sdk-typescript/commit/90a8da1dc937e9aea9fdf6862c3ddb414b39963a))
* **internal:** dependency updates ([#519](https://github.com/anthropics/anthropic-sdk-typescript/issues/519)) ([b7b0cd6](https://github.com/anthropics/anthropic-sdk-typescript/commit/b7b0cd6579cd987662e7118f8563f68c0903f8da))
* run tsc as part of lint script ([#513](https://github.com/anthropics/anthropic-sdk-typescript/issues/513)) ([c8127cf](https://github.com/anthropics/anthropic-sdk-typescript/commit/c8127cfa3bdd1370934fe122018e20fc659a4dbb))

## 0.27.1 (2024-08-27)

Full Changelog: [sdk-v0.27.0...sdk-v0.27.1](https://github.com/anthropics/anthropic-sdk-typescript/compare/sdk-v0.27.0...sdk-v0.27.1)

### Chores

* **ci:** check for build errors ([#511](https://github.com/anthropics/anthropic-sdk-typescript/issues/511)) ([3ab1d3d](https://github.com/anthropics/anthropic-sdk-typescript/commit/3ab1d3d936f5ba3500f2ce87012c38bd198c3cbd))

## 0.27.0 (2024-08-21)

Full Changelog: [sdk-v0.26.1...sdk-v0.27.0](https://github.com/anthropics/anthropic-sdk-typescript/compare/sdk-v0.26.1...sdk-v0.27.0)

### Features

* **client:** add support for browser usage ([#504](https://github.com/anthropics/anthropic-sdk-typescript/issues/504)) ([93c5f16](https://github.com/anthropics/anthropic-sdk-typescript/commit/93c5f16b4b8c3404bd67d6eb5a0556a8b0a5d027))


### Documentation

* **readme:** update formatting and clarity for CORS flag ([9cb2c35](https://github.com/anthropics/anthropic-sdk-typescript/commit/9cb2c35f92827eb8654b1669db5ba702770fcae4))

## 0.26.1 (2024-08-15)

Full Changelog: [sdk-v0.26.0...sdk-v0.26.1](https://github.com/anthropics/anthropic-sdk-typescript/compare/sdk-v0.26.0...sdk-v0.26.1)

### Chores

* **ci:** add CODEOWNERS file ([#498](https://github.com/anthropics/anthropic-sdk-typescript/issues/498)) ([c34433f](https://github.com/anthropics/anthropic-sdk-typescript/commit/c34433fb6528fdd00d189ea0a3b177d95c7c7fa9))
* **docs/api:** update prompt caching helpers ([04195a3](https://github.com/anthropics/anthropic-sdk-typescript/commit/04195a345d62c98f826e5eecdad20f497db5b3e5))

## 0.26.0 (2024-08-14)

Full Changelog: [sdk-v0.25.2...sdk-v0.26.0](https://github.com/anthropics/anthropic-sdk-typescript/compare/sdk-v0.25.2...sdk-v0.26.0)

### Features

* **api:** add prompt caching beta ([c920b77](https://github.com/anthropics/anthropic-sdk-typescript/commit/c920b77fc67bd839bfeb6716ceab9d7c9bbe7393))
* **client:** add streaming helpers ([39abc26](https://github.com/anthropics/anthropic-sdk-typescript/commit/39abc2635517d564ac8b7e63235f0a338fc4bed0))


### Chores

* **examples:** minor formatting changes ([#491](https://github.com/anthropics/anthropic-sdk-typescript/issues/491)) ([8afef58](https://github.com/anthropics/anthropic-sdk-typescript/commit/8afef584895ffa3f8382c98d2c0a3fc6138e9420))

## 0.25.2 (2024-08-12)

Full Changelog: [sdk-v0.25.1...sdk-v0.25.2](https://github.com/anthropics/anthropic-sdk-typescript/compare/sdk-v0.25.1...sdk-v0.25.2)

### Chores

* **ci:** bump prism mock server version ([#490](https://github.com/anthropics/anthropic-sdk-typescript/issues/490)) ([bfb27f5](https://github.com/anthropics/anthropic-sdk-typescript/commit/bfb27f54c9b4ff4f9ae06327db454f72431b5bf4))
* **ci:** minor changes ([#488](https://github.com/anthropics/anthropic-sdk-typescript/issues/488)) ([747fd97](https://github.com/anthropics/anthropic-sdk-typescript/commit/747fd973af594cc52f244b33f31bcf8079733e7d))

## 0.25.1 (2024-08-09)

Full Changelog: [sdk-v0.25.0...sdk-v0.25.1](https://github.com/anthropics/anthropic-sdk-typescript/compare/sdk-v0.25.0...sdk-v0.25.1)

### Chores

* **internal:** update publish npm script ([#483](https://github.com/anthropics/anthropic-sdk-typescript/issues/483)) ([fb862ff](https://github.com/anthropics/anthropic-sdk-typescript/commit/fb862ff18be308ff710a2f97716f0ad1a62b9fbd))
* **internal:** updates ([#487](https://github.com/anthropics/anthropic-sdk-typescript/issues/487)) ([67a3325](https://github.com/anthropics/anthropic-sdk-typescript/commit/67a3325aa05c5a19f06b0cb1e67517168427c300))
* sync openapi version ([#481](https://github.com/anthropics/anthropic-sdk-typescript/issues/481)) ([5fd7e21](https://github.com/anthropics/anthropic-sdk-typescript/commit/5fd7e219732a4483c2edd9a812049569b31943c4))
* sync openapi version ([#485](https://github.com/anthropics/anthropic-sdk-typescript/issues/485)) ([e74c522](https://github.com/anthropics/anthropic-sdk-typescript/commit/e74c522989cfb979ca916e416c7c14a349b32ef5))
* sync openapi version ([#486](https://github.com/anthropics/anthropic-sdk-typescript/issues/486)) ([ad98e9e](https://github.com/anthropics/anthropic-sdk-typescript/commit/ad98e9eca5db4f5a04bf8c26e4c53050985cec33))

## 0.25.0 (2024-07-29)

Full Changelog: [sdk-v0.24.3...sdk-v0.25.0](https://github.com/anthropics/anthropic-sdk-typescript/compare/sdk-v0.24.3...sdk-v0.25.0)

### Features

* add back compat alias for InputJsonDelta ([8b08161](https://github.com/anthropics/anthropic-sdk-typescript/commit/8b081613a50821b8dfa8a1251d42337a20607411))
* **client:** make request-id header more accessible ([#462](https://github.com/anthropics/anthropic-sdk-typescript/issues/462)) ([5ea6f8b](https://github.com/anthropics/anthropic-sdk-typescript/commit/5ea6f8be0696e3753d8624f72328a5cba3a86056))


### Bug Fixes

* **compat:** remove ReadableStream polyfill redundant since node v16 ([#478](https://github.com/anthropics/anthropic-sdk-typescript/issues/478)) ([75f5710](https://github.com/anthropics/anthropic-sdk-typescript/commit/75f5710d57e6f72b6770d32d9c6dd71bbfb43d85))
* use relative paths ([#475](https://github.com/anthropics/anthropic-sdk-typescript/issues/475)) ([a8ca93c](https://github.com/anthropics/anthropic-sdk-typescript/commit/a8ca93cc40464dc76118f7dd72e94c52693f3d63))


### Chores

* **bedrock:** use `chunk` for internal SSE parsing instead of `completion` ([#472](https://github.com/anthropics/anthropic-sdk-typescript/issues/472)) ([0f6190a](https://github.com/anthropics/anthropic-sdk-typescript/commit/0f6190a69d8986ac3779441eba43d345ec3fb342))
* **ci:** also run workflows for PRs targeting `next` ([#464](https://github.com/anthropics/anthropic-sdk-typescript/issues/464)) ([cc405a8](https://github.com/anthropics/anthropic-sdk-typescript/commit/cc405a8cc4ea26389b9d857d75818722d0bcbfcd))
* **docs:** fix incorrect client var names ([#479](https://github.com/anthropics/anthropic-sdk-typescript/issues/479)) ([a247935](https://github.com/anthropics/anthropic-sdk-typescript/commit/a247935a86b87b90209f493921661d20c9bc6457))
* **docs:** mention lack of support for web browser runtimes ([#468](https://github.com/anthropics/anthropic-sdk-typescript/issues/468)) ([968a7fb](https://github.com/anthropics/anthropic-sdk-typescript/commit/968a7fbb6cb779d17d9f6c485c0b61f241e327bc))
* **docs:** minor update to formatting of API link in README ([#467](https://github.com/anthropics/anthropic-sdk-typescript/issues/467)) ([50b9f2b](https://github.com/anthropics/anthropic-sdk-typescript/commit/50b9f2b0c3feb4707af2b9e5f006a3f726782803))
* **docs:** rename anthropic const to client ([#471](https://github.com/anthropics/anthropic-sdk-typescript/issues/471)) ([e1a7f9f](https://github.com/anthropics/anthropic-sdk-typescript/commit/e1a7f9f813077fb033c732c004c7bda85738a321))
* **docs:** use client instead of package name in Node examples ([#469](https://github.com/anthropics/anthropic-sdk-typescript/issues/469)) ([8961ebf](https://github.com/anthropics/anthropic-sdk-typescript/commit/8961ebf54bbab898667119c8d9551e33a4de6846))
* **internal:** add constant for default timeout ([#480](https://github.com/anthropics/anthropic-sdk-typescript/issues/480)) ([dc89753](https://github.com/anthropics/anthropic-sdk-typescript/commit/dc897537789c6b4bc31ee8238aad8ffaaa65df5e))
* **internal:** minor changes to tests ([#465](https://github.com/anthropics/anthropic-sdk-typescript/issues/465)) ([c1fd563](https://github.com/anthropics/anthropic-sdk-typescript/commit/c1fd563693bd354a81e0ae55c7355144f06b7f0b))
* **internal:** remove old reference to check-test-server ([8dc9afc](https://github.com/anthropics/anthropic-sdk-typescript/commit/8dc9afcf00c4a38c2d85171ebceafc5f6a47c117))
* sync spec ([#470](https://github.com/anthropics/anthropic-sdk-typescript/issues/470)) ([b493aa4](https://github.com/anthropics/anthropic-sdk-typescript/commit/b493aa49d3d6e67be22c3e8255dd4286e6bbcdeb))
* **tests:** update prism version ([#473](https://github.com/anthropics/anthropic-sdk-typescript/issues/473)) ([6f21ecf](https://github.com/anthropics/anthropic-sdk-typescript/commit/6f21ecfd781d04a7dc83641f069bb38d5584a320))


### Refactors

* extract model out to a named type and rename partialjson ([#477](https://github.com/anthropics/anthropic-sdk-typescript/issues/477)) ([d2d4e36](https://github.com/anthropics/anthropic-sdk-typescript/commit/d2d4e36b995cc84e8a3a7c64eb614011df399c5e))

## 0.24.3 (2024-07-01)

Full Changelog: [sdk-v0.24.2...sdk-v0.24.3](https://github.com/anthropics/anthropic-sdk-typescript/compare/sdk-v0.24.2...sdk-v0.24.3)

### Bug Fixes

* **types:** avoid errors on certain TS versions ([dd6aca5](https://github.com/anthropics/anthropic-sdk-typescript/commit/dd6aca56e58d52f09e67e227cccbf273b92adb13))

## 0.24.2 (2024-06-28)

Full Changelog: [sdk-v0.24.1...sdk-v0.24.2](https://github.com/anthropics/anthropic-sdk-typescript/compare/sdk-v0.24.1...sdk-v0.24.2)

### Bug Fixes

* **partial-json:** don't error on unknown tokens ([d212ce1](https://github.com/anthropics/anthropic-sdk-typescript/commit/d212ce152ca0b8846e7891636ad4ba287da50958))
* **partial-json:** handle `null` token properly ([f53742f](https://github.com/anthropics/anthropic-sdk-typescript/commit/f53742f497a33b8f0639a63cec828d430a19cb27))


### Chores

* gitignore test server logs ([#451](https://github.com/anthropics/anthropic-sdk-typescript/issues/451)) ([ee1308f](https://github.com/anthropics/anthropic-sdk-typescript/commit/ee1308f74e5544ed0ce53bfd14ca49d0f03bcffb))
* **tests:** add unit tests for partial-json-parser ([4fb3bea](https://github.com/anthropics/anthropic-sdk-typescript/commit/4fb3bea74538823c8ab359048f823029d4716277))

## 0.24.1 (2024-06-25)

Full Changelog: [sdk-v0.24.0...sdk-v0.24.1](https://github.com/anthropics/anthropic-sdk-typescript/compare/sdk-v0.24.0...sdk-v0.24.1)

### Bug Fixes

* **api:** add string to tool result block ([#448](https://github.com/anthropics/anthropic-sdk-typescript/issues/448)) ([87af4e9](https://github.com/anthropics/anthropic-sdk-typescript/commit/87af4e9280923ac73295f9b32086f82c2ed0c6f2))


### Chores

* **internal:** minor reformatting ([#444](https://github.com/anthropics/anthropic-sdk-typescript/issues/444)) ([46790bb](https://github.com/anthropics/anthropic-sdk-typescript/commit/46790bb462db01ae1725e120f2bdca0a89c8f722))
* **internal:** replace deprecated aws-sdk packages with [@smithy](https://github.com/smithy) ([#447](https://github.com/anthropics/anthropic-sdk-typescript/issues/447)) ([4328cbf](https://github.com/anthropics/anthropic-sdk-typescript/commit/4328cbf9e64f8bfc9b95a9048b18729c9a938ba5))

## 0.24.0 (2024-06-20)

Full Changelog: [sdk-v0.23.0...sdk-v0.24.0](https://github.com/anthropics/anthropic-sdk-typescript/compare/sdk-v0.23.0...sdk-v0.24.0)

### Features

* **api:** add new claude-3-5-sonnet-20240620 model ([#438](https://github.com/anthropics/anthropic-sdk-typescript/issues/438)) ([8d60d1b](https://github.com/anthropics/anthropic-sdk-typescript/commit/8d60d1b6fb14988a2257727a1aaab9fbc8f75be3))

## 0.23.0 (2024-06-14)

Full Changelog: [sdk-v0.22.0...sdk-v0.23.0](https://github.com/anthropics/anthropic-sdk-typescript/compare/sdk-v0.22.0...sdk-v0.23.0)

### Features

* support `application/octet-stream` request bodies ([#436](https://github.com/anthropics/anthropic-sdk-typescript/issues/436)) ([3a8e6ed](https://github.com/anthropics/anthropic-sdk-typescript/commit/3a8e6ed7cc057b77fabeaf8f774f6231836022d7))


### Bug Fixes

* allow git imports for pnpm ([#433](https://github.com/anthropics/anthropic-sdk-typescript/issues/433)) ([a4f5263](https://github.com/anthropics/anthropic-sdk-typescript/commit/a4f5263692aea74fbf91d0591958aca16c820e00))

## 0.22.0 (2024-05-30)

Full Changelog: [sdk-v0.21.1...sdk-v0.22.0](https://github.com/anthropics/anthropic-sdk-typescript/compare/sdk-v0.21.1...sdk-v0.22.0)

### Features

* **api/types:** add stream event type aliases with a Raw prefix ([#428](https://github.com/anthropics/anthropic-sdk-typescript/issues/428)) ([1e367e4](https://github.com/anthropics/anthropic-sdk-typescript/commit/1e367e4020fa4691c565c89bdfba40c2f6060871))
* **api:** tool use is GA and available on 3P ([#429](https://github.com/anthropics/anthropic-sdk-typescript/issues/429)) ([2decf85](https://github.com/anthropics/anthropic-sdk-typescript/commit/2decf85e7471932dad98c21d4ed2d476ab1588a6))
* **bedrock:** support tools ([91fc61a](https://github.com/anthropics/anthropic-sdk-typescript/commit/91fc61ae7246705d26e96a95dae38b46e9ad9290))
* **streaming:** add tools support ([4c83bb1](https://github.com/anthropics/anthropic-sdk-typescript/commit/4c83bb111735cd513c09d5ed57a5cb0888534afd))
* **vertex:** support tools ([acf0aa7](https://github.com/anthropics/anthropic-sdk-typescript/commit/acf0aa7571425c8582740616e24883c2ec65218b))


### Documentation

* **helpers:** mention inputJson event ([0ef0e39](https://github.com/anthropics/anthropic-sdk-typescript/commit/0ef0e39a870541bbe800b03c1bdcf88eb6e1350c))
* **readme:** add bundle size badge ([#426](https://github.com/anthropics/anthropic-sdk-typescript/issues/426)) ([bf7c1fd](https://github.com/anthropics/anthropic-sdk-typescript/commit/bf7c1fdaf3476d5c43079e8a0789ed0dd0c807a6))

## 0.21.1 (2024-05-21)

Full Changelog: [sdk-v0.21.0...sdk-v0.21.1](https://github.com/anthropics/anthropic-sdk-typescript/compare/sdk-v0.21.0...sdk-v0.21.1)

### Chores

* **docs:** fix typo ([#423](https://github.com/anthropics/anthropic-sdk-typescript/issues/423)) ([d42f458](https://github.com/anthropics/anthropic-sdk-typescript/commit/d42f45820347171bd456b0038406a53b098a4fa2))
* **internal:** run build script over sub-packages ([6f04f66](https://github.com/anthropics/anthropic-sdk-typescript/commit/6f04f6689603ef5a59ce15f490d74392241694c3))

## 0.21.0 (2024-05-16)

Full Changelog: [sdk-v0.20.9...sdk-v0.21.0](https://github.com/anthropics/anthropic-sdk-typescript/compare/sdk-v0.20.9...sdk-v0.21.0)

### Features

* **api:** add `tool_choice` param, image block params inside `tool_result.content`, and streaming for `tool_use` blocks ([#418](https://github.com/anthropics/anthropic-sdk-typescript/issues/418)) ([421a1e6](https://github.com/anthropics/anthropic-sdk-typescript/commit/421a1e6f53cbb2f440e3668be3e13475976eebbf))


### Chores

* **docs:** add SECURITY.md ([#411](https://github.com/anthropics/anthropic-sdk-typescript/issues/411)) ([bf2ad84](https://github.com/anthropics/anthropic-sdk-typescript/commit/bf2ad8496d97de46b28575dfa37fa9cf15341eb4))
* **internal:** add slightly better logging to scripts ([#415](https://github.com/anthropics/anthropic-sdk-typescript/issues/415)) ([7a042d2](https://github.com/anthropics/anthropic-sdk-typescript/commit/7a042d2dd5a5e310f15c02277c7f7a19e9772872))
* **internal:** fix generated version numbers ([#413](https://github.com/anthropics/anthropic-sdk-typescript/issues/413)) ([ea77063](https://github.com/anthropics/anthropic-sdk-typescript/commit/ea770630897bb85caaecd39bccf478e4dd3f169c))

## 0.20.9 (2024-05-07)

Full Changelog: [sdk-v0.20.8...sdk-v0.20.9](https://github.com/anthropics/anthropic-sdk-typescript/compare/sdk-v0.20.8...sdk-v0.20.9)

### Bug Fixes

* **package:** revert recent client file change ([#409](https://github.com/anthropics/anthropic-sdk-typescript/issues/409)) ([9054249](https://github.com/anthropics/anthropic-sdk-typescript/commit/90542499ccf9f5d020e71e1c8dc8935e0c86ede4))


### Chores

* **internal:** add link to openapi spec ([#406](https://github.com/anthropics/anthropic-sdk-typescript/issues/406)) ([39c856d](https://github.com/anthropics/anthropic-sdk-typescript/commit/39c856d02abbb1d54efbacef087cc89b79bce017))
* **internal:** bump prism version ([#407](https://github.com/anthropics/anthropic-sdk-typescript/issues/407)) ([0c1eb5d](https://github.com/anthropics/anthropic-sdk-typescript/commit/0c1eb5d5c500ea95fbf9a5ccce37c74170c6a84f))
* **internal:** move client class to separate file ([#408](https://github.com/anthropics/anthropic-sdk-typescript/issues/408)) ([b5e1e4a](https://github.com/anthropics/anthropic-sdk-typescript/commit/b5e1e4a68c9fc00bede9134fa2214480bbbf5f2d))
* **internal:** refactor scripts ([#404](https://github.com/anthropics/anthropic-sdk-typescript/issues/404)) ([f60e2d8](https://github.com/anthropics/anthropic-sdk-typescript/commit/f60e2d81bb241063507d2d7e728c78e78c1c5e51))

## 0.20.8 (2024-04-29)

Full Changelog: [sdk-v0.20.7...sdk-v0.20.8](https://github.com/anthropics/anthropic-sdk-typescript/compare/sdk-v0.20.7...sdk-v0.20.8)

### Chores

* **internal:** add scripts/test and scripts/mock ([#403](https://github.com/anthropics/anthropic-sdk-typescript/issues/403)) ([bdc6011](https://github.com/anthropics/anthropic-sdk-typescript/commit/bdc601192d651f9a7f6bf822c631db1d652d796c))
* **internal:** use actions/checkout@v4 for codeflow ([#400](https://github.com/anthropics/anthropic-sdk-typescript/issues/400)) ([6d565d3](https://github.com/anthropics/anthropic-sdk-typescript/commit/6d565d366f8787e87cbe9ac851e42c13f88c2579))

## 0.20.7 (2024-04-24)

Full Changelog: [sdk-v0.20.6...sdk-v0.20.7](https://github.com/anthropics/anthropic-sdk-typescript/compare/sdk-v0.20.6...sdk-v0.20.7)

### Chores

* **internal:** use @swc/jest for running tests ([#397](https://github.com/anthropics/anthropic-sdk-typescript/issues/397)) ([0dbca67](https://github.com/anthropics/anthropic-sdk-typescript/commit/0dbca679f26f4a301810290601cc41f18525fe6e))

## 0.20.6 (2024-04-17)

Full Changelog: [sdk-v0.20.5...sdk-v0.20.6](https://github.com/anthropics/anthropic-sdk-typescript/compare/sdk-v0.20.5...sdk-v0.20.6)

### Build System

* configure UTF-8 locale in devcontainer ([#393](https://github.com/anthropics/anthropic-sdk-typescript/issues/393)) ([db10244](https://github.com/anthropics/anthropic-sdk-typescript/commit/db10244fa87a653c48bbcc2fffbad206dbe39645))

## 0.20.5 (2024-04-15)

Full Changelog: [sdk-v0.20.4...sdk-v0.20.5](https://github.com/anthropics/anthropic-sdk-typescript/compare/sdk-v0.20.4...sdk-v0.20.5)

### Chores

* **internal:** formatting ([#390](https://github.com/anthropics/anthropic-sdk-typescript/issues/390)) ([b7861b9](https://github.com/anthropics/anthropic-sdk-typescript/commit/b7861b940dc9c1c21eb6edf3bac8d1d62d2d372f))

## 0.20.4 (2024-04-11)

Full Changelog: [sdk-v0.20.3...sdk-v0.20.4](https://github.com/anthropics/anthropic-sdk-typescript/compare/sdk-v0.20.3...sdk-v0.20.4)

### Chores

* **internal:** update gitignore ([#388](https://github.com/anthropics/anthropic-sdk-typescript/issues/388)) ([03f03a2](https://github.com/anthropics/anthropic-sdk-typescript/commit/03f03a22532680a3b9bbd2e49116ef760b07a498))

## 0.20.3 (2024-04-10)

Full Changelog: [sdk-v0.20.2...sdk-v0.20.3](https://github.com/anthropics/anthropic-sdk-typescript/compare/sdk-v0.20.2...sdk-v0.20.3)

### Bug Fixes

* **vertex:** correct core client dependency constraint ([#384](https://github.com/anthropics/anthropic-sdk-typescript/issues/384)) ([de29699](https://github.com/anthropics/anthropic-sdk-typescript/commit/de2969902b68b5c46b6e682b8b947426c6ccf195))

## 0.20.2 (2024-04-09)

Full Changelog: [sdk-v0.20.1...sdk-v0.20.2](https://github.com/anthropics/anthropic-sdk-typescript/compare/sdk-v0.20.1...sdk-v0.20.2)

### Chores

* **internal:** update lock files ([#377](https://github.com/anthropics/anthropic-sdk-typescript/issues/377)) ([6d239ef](https://github.com/anthropics/anthropic-sdk-typescript/commit/6d239efaca730baba374a1b49f6b1a4037b3e163))

## 0.20.1 (2024-04-04)

Full Changelog: [sdk-v0.20.0...sdk-v0.20.1](https://github.com/anthropics/anthropic-sdk-typescript/compare/sdk-v0.20.0...sdk-v0.20.1)

### Documentation

* **readme:** mention tool use ([#375](https://github.com/anthropics/anthropic-sdk-typescript/issues/375)) ([72356dd](https://github.com/anthropics/anthropic-sdk-typescript/commit/72356dd9c498344074c292ffdab602d54c4fa13e))

## 0.20.0 (2024-04-04)

Full Changelog: [sdk-v0.19.2...sdk-v0.20.0](https://github.com/anthropics/anthropic-sdk-typescript/compare/sdk-v0.19.2...sdk-v0.20.0)

### Features

* **api:** tool use beta ([#374](https://github.com/anthropics/anthropic-sdk-typescript/issues/374)) ([e28514a](https://github.com/anthropics/anthropic-sdk-typescript/commit/e28514a305908f71e98bc33123bc99ed6bf7348f))


### Bug Fixes

* **types:** correctly mark type as a required property in requests ([#371](https://github.com/anthropics/anthropic-sdk-typescript/issues/371)) ([a04edd8](https://github.com/anthropics/anthropic-sdk-typescript/commit/a04edd8d7f4c552281b37a44099edf432d7fcb27))


### Chores

* **types:** consistent naming for text block types ([#373](https://github.com/anthropics/anthropic-sdk-typescript/issues/373)) ([84a6a58](https://github.com/anthropics/anthropic-sdk-typescript/commit/84a6a58ff978cc274b85656ca4394396e8b360e3))

## 0.19.2 (2024-04-04)

Full Changelog: [sdk-v0.19.1...sdk-v0.19.2](https://github.com/anthropics/anthropic-sdk-typescript/compare/sdk-v0.19.1...sdk-v0.19.2)

### Bug Fixes

* **streaming:** handle special line characters and fix multi-byte character decoding ([#370](https://github.com/anthropics/anthropic-sdk-typescript/issues/370)) ([7a97b38](https://github.com/anthropics/anthropic-sdk-typescript/commit/7a97b38e389809ef75c307d26fc671c829b5ea29))


### Chores

* **deps:** bump yarn to v1.22.22 ([#369](https://github.com/anthropics/anthropic-sdk-typescript/issues/369)) ([603d7b1](https://github.com/anthropics/anthropic-sdk-typescript/commit/603d7b17411bc25a562acb80ebde71ae058892d0))
* **deps:** remove unused dependency digest-fetch ([#368](https://github.com/anthropics/anthropic-sdk-typescript/issues/368)) ([df1df0f](https://github.com/anthropics/anthropic-sdk-typescript/commit/df1df0f509682841c703fa1ea5062a796cfe2091))


### Documentation

* **readme:** change undocumented params wording ([#363](https://github.com/anthropics/anthropic-sdk-typescript/issues/363)) ([4222e08](https://github.com/anthropics/anthropic-sdk-typescript/commit/4222e088aff5e26a3d2fbe1b622781c6194b0469))

## 0.19.1 (2024-03-29)

Full Changelog: [sdk-v0.19.0...sdk-v0.19.1](https://github.com/anthropics/anthropic-sdk-typescript/compare/sdk-v0.19.0...sdk-v0.19.1)

### Bug Fixes

* **client:** correctly send deno version header ([#354](https://github.com/anthropics/anthropic-sdk-typescript/issues/354)) ([ad5162b](https://github.com/anthropics/anthropic-sdk-typescript/commit/ad5162be2ccb122eb355577f481732121b130b0b))
* handle process.env being undefined in debug func ([#351](https://github.com/anthropics/anthropic-sdk-typescript/issues/351)) ([3b0f38a](https://github.com/anthropics/anthropic-sdk-typescript/commit/3b0f38ab427ae7d31c800cd5c8be1653da9ae709))
* **streaming:** correct accumulation of output tokens ([#361](https://github.com/anthropics/anthropic-sdk-typescript/issues/361)) ([76af283](https://github.com/anthropics/anthropic-sdk-typescript/commit/76af283596530ccd3a77ed86788bc0ea1e93f3c1))
* **types:** correct typo claude-2.1' to claude-2.1 ([#352](https://github.com/anthropics/anthropic-sdk-typescript/issues/352)) ([0d5efb9](https://github.com/anthropics/anthropic-sdk-typescript/commit/0d5efb9a0b9eb3ebe1df5ed10164fadfd886eac6))


### Chores

* **internal:** add type ([#359](https://github.com/anthropics/anthropic-sdk-typescript/issues/359)) ([9456414](https://github.com/anthropics/anthropic-sdk-typescript/commit/945641467deffb674f762920955c98d10f287c8e))


### Documentation

* **bedrock:** fix dead link ([#356](https://github.com/anthropics/anthropic-sdk-typescript/issues/356)) ([a953e00](https://github.com/anthropics/anthropic-sdk-typescript/commit/a953e0070698f3238b728ffe06a056a9f2d6b7ff))
* **readme:** consistent use of sentence case in headings ([#347](https://github.com/anthropics/anthropic-sdk-typescript/issues/347)) ([30f45d1](https://github.com/anthropics/anthropic-sdk-typescript/commit/30f45d14a534d7392dfcc4fb503bf07ab8cf038d))
* **readme:** document how to make undocumented requests ([#349](https://github.com/anthropics/anthropic-sdk-typescript/issues/349)) ([f92c50a](https://github.com/anthropics/anthropic-sdk-typescript/commit/f92c50ac6d9d1b8bdb837e52414aafd3224553da))

## 0.19.0 (2024-03-19)

Full Changelog: [sdk-v0.18.0...sdk-v0.19.0](https://github.com/anthropics/anthropic-sdk-typescript/compare/sdk-v0.18.0...sdk-v0.19.0)

### Features

* **vertex:** add support for overriding google auth ([#338](https://github.com/anthropics/anthropic-sdk-typescript/issues/338)) ([28d98c4](https://github.com/anthropics/anthropic-sdk-typescript/commit/28d98c487257a3c6b3c6d84597768d484fadb86d))
* **vertex:** api is no longer in private beta ([#344](https://github.com/anthropics/anthropic-sdk-typescript/issues/344)) ([892127c](https://github.com/anthropics/anthropic-sdk-typescript/commit/892127cdac059eee11c1a322a5512f9250868023))


### Bug Fixes

* **internal:** make toFile use input file's options ([#343](https://github.com/anthropics/anthropic-sdk-typescript/issues/343)) ([2dc2174](https://github.com/anthropics/anthropic-sdk-typescript/commit/2dc217441d6da8f2192b3e81b03c985383b6816e))


### Chores

* **internal:** update generated pragma comment ([#341](https://github.com/anthropics/anthropic-sdk-typescript/issues/341)) ([fd60f63](https://github.com/anthropics/anthropic-sdk-typescript/commit/fd60f63d5e5cd978b287d66fd95deabe2ff089d2))


### Documentation

* fix typo in CONTRIBUTING.md ([#340](https://github.com/anthropics/anthropic-sdk-typescript/issues/340)) ([ba9f3fa](https://github.com/anthropics/anthropic-sdk-typescript/commit/ba9f3faa5e3d116fce232d81f554b2f95f573ec8))

## 0.18.0 (2024-03-13)

Full Changelog: [sdk-v0.17.2...sdk-v0.18.0](https://github.com/anthropics/anthropic-sdk-typescript/compare/sdk-v0.17.2...sdk-v0.18.0)

### Features

* **api:** add haiku model ([#333](https://github.com/anthropics/anthropic-sdk-typescript/issues/333)) ([11becc6](https://github.com/anthropics/anthropic-sdk-typescript/commit/11becc64a8b07b353835678e063a70e3a0bd85e3))


### Documentation

* update models in vertex examples ([#331](https://github.com/anthropics/anthropic-sdk-typescript/issues/331)) ([3d139b3](https://github.com/anthropics/anthropic-sdk-typescript/commit/3d139b374179ef5540a8e9436df06501c6ada6c5))

## 0.17.2 (2024-03-12)

Full Changelog: [sdk-v0.17.1...sdk-v0.17.2](https://github.com/anthropics/anthropic-sdk-typescript/compare/sdk-v0.17.1...sdk-v0.17.2)

### Chores

* **internal:** add explicit type annotation to decoder ([#324](https://github.com/anthropics/anthropic-sdk-typescript/issues/324)) ([7e172c7](https://github.com/anthropics/anthropic-sdk-typescript/commit/7e172c74f75414ee246cbd71104454c9e81efc0d))

## 0.17.1 (2024-03-06)

Full Changelog: [sdk-v0.17.0...sdk-v0.17.1](https://github.com/anthropics/anthropic-sdk-typescript/compare/sdk-v0.17.0...sdk-v0.17.1)

### Documentation

* deprecate old access token getter ([#322](https://github.com/anthropics/anthropic-sdk-typescript/issues/322)) ([1110548](https://github.com/anthropics/anthropic-sdk-typescript/commit/1110548d4543fab83bc0ef3beb99a75711cb028a))
* remove extraneous --save and yarn install instructions ([#323](https://github.com/anthropics/anthropic-sdk-typescript/issues/323)) ([775ecb9](https://github.com/anthropics/anthropic-sdk-typescript/commit/775ecb9ef3ab17e88dabc149faa0876cd6ab5f0b))

## 0.17.0 (2024-03-06)

Full Changelog: [sdk-v0.16.1...sdk-v0.17.0](https://github.com/anthropics/anthropic-sdk-typescript/compare/sdk-v0.16.1...sdk-v0.17.0)

### Features

* **api:** add enum to model param for message ([#315](https://github.com/anthropics/anthropic-sdk-typescript/issues/315)) ([0c44de0](https://github.com/anthropics/anthropic-sdk-typescript/commit/0c44de01a5d5fc6dda3667f03779eb029247c18e))


### Bug Fixes

* **streaming:** correctly handle trailing new lines in byte chunks ([#317](https://github.com/anthropics/anthropic-sdk-typescript/issues/317)) ([0147b46](https://github.com/anthropics/anthropic-sdk-typescript/commit/0147b4693bd4b1dc3c9cba04a7082aad3c3cb42c))


### Chores

* **types:** fix accidental exposure of Buffer type to cloudflare ([#319](https://github.com/anthropics/anthropic-sdk-typescript/issues/319)) ([a5e4462](https://github.com/anthropics/anthropic-sdk-typescript/commit/a5e4462bcf054e8324cbcaa31d1b85ffc58113fd))


### Documentation

* **readme:** fix https proxy example ([#310](https://github.com/anthropics/anthropic-sdk-typescript/issues/310)) ([99d3c54](https://github.com/anthropics/anthropic-sdk-typescript/commit/99d3c545f45230ec5862ddbbfcb64f46b54d7d13))
* **readme:** fix https proxy example ([#311](https://github.com/anthropics/anthropic-sdk-typescript/issues/311)) ([ffb603c](https://github.com/anthropics/anthropic-sdk-typescript/commit/ffb603c15a0f5d396c96ac545a0cdd0c814ec4ef))

## 0.16.1 (2024-03-04)

Full Changelog: [sdk-v0.16.0...sdk-v0.16.1](https://github.com/anthropics/anthropic-sdk-typescript/compare/sdk-v0.16.0...sdk-v0.16.1)

### Chores

* fix error handler in readme ([#307](https://github.com/anthropics/anthropic-sdk-typescript/issues/307)) ([5007a1e](https://github.com/anthropics/anthropic-sdk-typescript/commit/5007a1e71907648ea44e1663f5b7f71bb20d001d))


### Documentation

* **readme:** reference bedrock sdk ([#309](https://github.com/anthropics/anthropic-sdk-typescript/issues/309)) ([0fd0416](https://github.com/anthropics/anthropic-sdk-typescript/commit/0fd041617eca18dd506efffe5a4e2505dd1aa004))

## 0.16.0 (2024-03-04)

Full Changelog: [sdk-v0.15.0...sdk-v0.16.0](https://github.com/anthropics/anthropic-sdk-typescript/compare/sdk-v0.15.0...sdk-v0.16.0)

### Features

* **bedrock:** add messages API ([#305](https://github.com/anthropics/anthropic-sdk-typescript/issues/305)) ([8b7f89e](https://github.com/anthropics/anthropic-sdk-typescript/commit/8b7f89e1e60416f9ad5b575d43238a4259654395))


### Chores

* update examples ([459956a](https://github.com/anthropics/anthropic-sdk-typescript/commit/459956ac44b5a2fd1dd0d0828e0281875b5900e9))

## 0.15.0 (2024-03-04)

Full Changelog: [sdk-v0.14.1...sdk-v0.15.0](https://github.com/anthropics/anthropic-sdk-typescript/compare/sdk-v0.14.1...sdk-v0.15.0)

### Features

* **messages:** add support for image inputs ([#303](https://github.com/anthropics/anthropic-sdk-typescript/issues/303)) ([7663bd6](https://github.com/anthropics/anthropic-sdk-typescript/commit/7663bd6e1a4427483cf5f13889bc5c63314e5bae))


### Bug Fixes

* **MessageStream:** handle errors more gracefully in async iterator ([#301](https://github.com/anthropics/anthropic-sdk-typescript/issues/301)) ([9cc0daa](https://github.com/anthropics/anthropic-sdk-typescript/commit/9cc0daa9af5717953933e12b487bdbdd5b762cc7))


### Chores

* **docs:** mention install from git repo ([#302](https://github.com/anthropics/anthropic-sdk-typescript/issues/302)) ([dd2627b](https://github.com/anthropics/anthropic-sdk-typescript/commit/dd2627bc6404afbdccb2c2b66ee0dfcc3fc80031))
* **internal:** update deps ([#296](https://github.com/anthropics/anthropic-sdk-typescript/issues/296)) ([8804a92](https://github.com/anthropics/anthropic-sdk-typescript/commit/8804a92e3c873d712cac75089af0e82104e6381c))


### Documentation

* **contributing:** improve wording ([#299](https://github.com/anthropics/anthropic-sdk-typescript/issues/299)) ([7697fa1](https://github.com/anthropics/anthropic-sdk-typescript/commit/7697fa1a3b680015c55ed715a1496c727630a3dc))
* **readme:** fix typo in custom fetch implementation ([#300](https://github.com/anthropics/anthropic-sdk-typescript/issues/300)) ([a4974c3](https://github.com/anthropics/anthropic-sdk-typescript/commit/a4974c3080c6b592c2a25367932481a154e6c280))

## 0.14.1 (2024-02-22)

Full Changelog: [sdk-v0.14.0...sdk-v0.14.1](https://github.com/anthropics/anthropic-sdk-typescript/compare/sdk-v0.14.0...sdk-v0.14.1)

### Chores

* **ci:** update actions/setup-node action to v4 ([#295](https://github.com/anthropics/anthropic-sdk-typescript/issues/295)) ([359a856](https://github.com/anthropics/anthropic-sdk-typescript/commit/359a856c4c93d962ca3e117f4dd799849eb5fa7d))
* **docs:** remove references to old bedrock package ([#289](https://github.com/anthropics/anthropic-sdk-typescript/issues/289)) ([33b935e](https://github.com/anthropics/anthropic-sdk-typescript/commit/33b935e3d840346dd464445901846d2b22888e1c))
* **internal:** refactor release environment script ([#294](https://github.com/anthropics/anthropic-sdk-typescript/issues/294)) ([b7f8714](https://github.com/anthropics/anthropic-sdk-typescript/commit/b7f87143b16ad413adb943297e65473fd9b93b71))


### Documentation

* **readme:** fix header for streaming helpers ([#293](https://github.com/anthropics/anthropic-sdk-typescript/issues/293)) ([7278e6f](https://github.com/anthropics/anthropic-sdk-typescript/commit/7278e6f7d62d837c2af0b1a440dfa97b6a3f6b4e))


### Refactors

* **api:** mark completions API as legacy ([#291](https://github.com/anthropics/anthropic-sdk-typescript/issues/291)) ([c78e2e2](https://github.com/anthropics/anthropic-sdk-typescript/commit/c78e2e215067fabcc3eaee0a537213f55735b42e))

## 0.14.0 (2024-02-13)

Full Changelog: [sdk-v0.13.1...sdk-v0.14.0](https://github.com/anthropics/anthropic-sdk-typescript/compare/sdk-v0.13.1...sdk-v0.14.0)

### ⚠ BREAKING CHANGES

* **api:** messages is generally available ([#287](https://github.com/anthropics/anthropic-sdk-typescript/issues/287))

### Features

* **api:** messages is generally available ([#287](https://github.com/anthropics/anthropic-sdk-typescript/issues/287)) ([be0a828](https://github.com/anthropics/anthropic-sdk-typescript/commit/be0a82883cf9b1b9d2944525b86e40f2b42cea4f))

## 0.13.1 (2024-02-07)

Full Changelog: [sdk-v0.13.0...sdk-v0.13.1](https://github.com/anthropics/anthropic-sdk-typescript/compare/sdk-v0.13.0...sdk-v0.13.1)

### Chores

* **internal:** reformat pacakge.json ([#284](https://github.com/anthropics/anthropic-sdk-typescript/issues/284)) ([3760c68](https://github.com/anthropics/anthropic-sdk-typescript/commit/3760c68f207b596261da336cbe62b4b84fb1763f))
* respect `application/vnd.api+json` content-type header ([#286](https://github.com/anthropics/anthropic-sdk-typescript/issues/286)) ([daf0cae](https://github.com/anthropics/anthropic-sdk-typescript/commit/daf0cae6087580d61d4423e113259c8315c2b85a))

## 0.13.0 (2024-02-02)

Full Changelog: [sdk-v0.12.8...sdk-v0.13.0](https://github.com/anthropics/anthropic-sdk-typescript/compare/sdk-v0.12.8...sdk-v0.13.0)

### Features

* **api:** add new usage response fields ([#281](https://github.com/anthropics/anthropic-sdk-typescript/issues/281)) ([77bd18f](https://github.com/anthropics/anthropic-sdk-typescript/commit/77bd18fb3d149c0706664304102fc5f12830f761))


### Chores

* **package:** fix formatting ([#283](https://github.com/anthropics/anthropic-sdk-typescript/issues/283)) ([f88579a](https://github.com/anthropics/anthropic-sdk-typescript/commit/f88579a0768e0a7d5064eec9e1dd79e86c66bce7))

## 0.12.8 (2024-02-02)

Full Changelog: [sdk-v0.12.7...sdk-v0.12.8](https://github.com/anthropics/anthropic-sdk-typescript/compare/sdk-v0.12.7...sdk-v0.12.8)

### Chores

* **interal:** make link to api.md relative ([#278](https://github.com/anthropics/anthropic-sdk-typescript/issues/278)) ([46f8c28](https://github.com/anthropics/anthropic-sdk-typescript/commit/46f8c2805af75a5a733fdaa53936765a483471cb))
* **internal:** enable building when git installed ([#279](https://github.com/anthropics/anthropic-sdk-typescript/issues/279)) ([3065001](https://github.com/anthropics/anthropic-sdk-typescript/commit/3065001610041b0c74cc640b72f646b6ff867db1))


### Documentation

* add a CONTRIBUTING.md ([#280](https://github.com/anthropics/anthropic-sdk-typescript/issues/280)) ([5b53551](https://github.com/anthropics/anthropic-sdk-typescript/commit/5b535512f2eacdb9f2fef795c85f2d2aaeedaea3))

## 0.12.7 (2024-01-31)

Full Changelog: [sdk-v0.12.6...sdk-v0.12.7](https://github.com/anthropics/anthropic-sdk-typescript/compare/sdk-v0.12.6...sdk-v0.12.7)

### Chores

* **bedrock:** move bedrock SDK to the main repo ([#274](https://github.com/anthropics/anthropic-sdk-typescript/issues/274)) ([b4ef3a8](https://github.com/anthropics/anthropic-sdk-typescript/commit/b4ef3a854e447744a1e270ec1e7e6da81b98ade3))
* **ci:** fix publish packages script ([#272](https://github.com/anthropics/anthropic-sdk-typescript/issues/272)) ([db3585d](https://github.com/anthropics/anthropic-sdk-typescript/commit/db3585daf759c9794ec307b05a568527a2e7df99))

## 0.12.6 (2024-01-30)

Full Changelog: [sdk-v0.12.5...sdk-v0.12.6](https://github.com/anthropics/anthropic-sdk-typescript/compare/sdk-v0.12.5...sdk-v0.12.6)

### Chores

* **internal:** support pre-release versioning ([#270](https://github.com/anthropics/anthropic-sdk-typescript/issues/270)) ([566069d](https://github.com/anthropics/anthropic-sdk-typescript/commit/566069d4eb1dbcc2123f4b455f855b0748d586ee))

## 0.12.5 (2024-01-25)

Full Changelog: [sdk-v0.12.4...sdk-v0.12.5](https://github.com/anthropics/anthropic-sdk-typescript/compare/sdk-v0.12.4...sdk-v0.12.5)

### Chores

* **internal:** don't re-export streaming type ([#267](https://github.com/anthropics/anthropic-sdk-typescript/issues/267)) ([bcae5a9](https://github.com/anthropics/anthropic-sdk-typescript/commit/bcae5a95078dfe091d01823cd38cf3c63d28026d))
* **internal:** update release-please config ([#269](https://github.com/anthropics/anthropic-sdk-typescript/issues/269)) ([80952e6](https://github.com/anthropics/anthropic-sdk-typescript/commit/80952e6ff6aea24ade9ea45dcbe8bb61da385304))

## 0.12.4 (2024-01-23)

Full Changelog: [sdk-v0.12.3...sdk-v0.12.4](https://github.com/anthropics/anthropic-sdk-typescript/compare/sdk-v0.12.3...sdk-v0.12.4)

### Chores

* **internal:** add internal helpers & improve build scripts ([#261](https://github.com/anthropics/anthropic-sdk-typescript/issues/261)) ([4c1504a](https://github.com/anthropics/anthropic-sdk-typescript/commit/4c1504abc7eb8685a8409c4a19dc46d83ea26392))
* **internal:** minor streaming updates ([#264](https://github.com/anthropics/anthropic-sdk-typescript/issues/264)) ([d4414ff](https://github.com/anthropics/anthropic-sdk-typescript/commit/d4414ffeafbc47769b91c4b2681f130b46d1a7c1))
* **internal:** update resource client type ([#263](https://github.com/anthropics/anthropic-sdk-typescript/issues/263)) ([bc4f115](https://github.com/anthropics/anthropic-sdk-typescript/commit/bc4f115900cbeba1ff09d6f3cec79e639a8fda5e))

## 0.12.3 (2024-01-19)

Full Changelog: [v0.12.2...v0.12.3](https://github.com/anthropics/anthropic-sdk-typescript/compare/v0.12.2...v0.12.3)

### Bug Fixes

* allow body type in RequestOptions to be null ([#259](https://github.com/anthropics/anthropic-sdk-typescript/issues/259)) ([2f98de1](https://github.com/anthropics/anthropic-sdk-typescript/commit/2f98de1a42568b1242ce313ba046febb1c6625b5))

## 0.12.2 (2024-01-18)

Full Changelog: [v0.12.1...v0.12.2](https://github.com/anthropics/anthropic-sdk-typescript/compare/v0.12.1...v0.12.2)

### Bug Fixes

* **ci:** ignore stainless-app edits to release PR title ([#258](https://github.com/anthropics/anthropic-sdk-typescript/issues/258)) ([87e4ba8](https://github.com/anthropics/anthropic-sdk-typescript/commit/87e4ba82c5b498f881db9590edbfd68c8aba0930))
* **types:** accept undefined for optional client options ([#257](https://github.com/anthropics/anthropic-sdk-typescript/issues/257)) ([a0e2c4a](https://github.com/anthropics/anthropic-sdk-typescript/commit/a0e2c4a4c4a269ad011d9a6c717c1ded2405711b))
* use default base url if BASE_URL env var is blank ([#250](https://github.com/anthropics/anthropic-sdk-typescript/issues/250)) ([e38f32f](https://github.com/anthropics/anthropic-sdk-typescript/commit/e38f32f52398f3a082eb745e85179242ecee7663))


### Chores

* **internal:** debug logging for retries; speculative retry-after-ms support ([#256](https://github.com/anthropics/anthropic-sdk-typescript/issues/256)) ([b4b70fd](https://github.com/anthropics/anthropic-sdk-typescript/commit/b4b70fdbee45dd2a68e46135db45b61381538ae8))
* **internal:** narrow type into stringifyQuery ([#253](https://github.com/anthropics/anthropic-sdk-typescript/issues/253)) ([3f42e07](https://github.com/anthropics/anthropic-sdk-typescript/commit/3f42e0702ab55cd841c0dc186732028d2fb9f5bb))


### Documentation

* fix missing async in readme code sample ([#255](https://github.com/anthropics/anthropic-sdk-typescript/issues/255)) ([553fb37](https://github.com/anthropics/anthropic-sdk-typescript/commit/553fb37159a9424a40df1e0f6bb36962ba9f5be8))
* **readme:** improve api reference ([#254](https://github.com/anthropics/anthropic-sdk-typescript/issues/254)) ([3721927](https://github.com/anthropics/anthropic-sdk-typescript/commit/3721927e895d42c167e2464f30f7f2addb690ec6))

## 0.12.1 (2024-01-08)

Full Changelog: [v0.12.0...v0.12.1](https://github.com/anthropics/anthropic-sdk-typescript/compare/v0.12.0...v0.12.1)

### Bug Fixes

* **headers:** always send lowercase headers and strip undefined (BREAKING in rare cases) ([#245](https://github.com/anthropics/anthropic-sdk-typescript/issues/245)) ([7703066](https://github.com/anthropics/anthropic-sdk-typescript/commit/77030661f5612ea5312cb2fecf7987024ffd6ede))


### Chores

* add .keep files for examples and custom code directories ([#249](https://github.com/anthropics/anthropic-sdk-typescript/issues/249)) ([26b9062](https://github.com/anthropics/anthropic-sdk-typescript/commit/26b9062c7489dd3ee7f620edfea9888f92a859d7))
* **internal:** improve type signatures ([#247](https://github.com/anthropics/anthropic-sdk-typescript/issues/247)) ([40edd29](https://github.com/anthropics/anthropic-sdk-typescript/commit/40edd299a83f1f60e973080d1fa84f6f42752663))

## 0.12.0 (2023-12-21)

Full Changelog: [v0.11.0...v0.12.0](https://github.com/anthropics/anthropic-sdk-typescript/compare/v0.11.0...v0.12.0)

### ⚠ BREAKING CHANGES

* remove anthropic-beta and x-api-key headers from param types ([#243](https://github.com/anthropics/anthropic-sdk-typescript/issues/243))

### Bug Fixes

* remove anthropic-beta and x-api-key headers from param types ([#243](https://github.com/anthropics/anthropic-sdk-typescript/issues/243)) ([60f67ae](https://github.com/anthropics/anthropic-sdk-typescript/commit/60f67ae757cfe8e482327f508a802b30ec3805a0))


### Documentation

* **readme:** add streaming helper documentation ([#238](https://github.com/anthropics/anthropic-sdk-typescript/issues/238)) ([d74ee71](https://github.com/anthropics/anthropic-sdk-typescript/commit/d74ee7159f366a3f78091eacdcea3049c1e81ec7))
* **readme:** remove old migration guide ([#236](https://github.com/anthropics/anthropic-sdk-typescript/issues/236)) ([65dff0a](https://github.com/anthropics/anthropic-sdk-typescript/commit/65dff0adb2ec836b81da4f71fb94a316c5f1a942))
* reformat README.md ([#241](https://github.com/anthropics/anthropic-sdk-typescript/issues/241)) ([eb12705](https://github.com/anthropics/anthropic-sdk-typescript/commit/eb12705a7d975f584ca31f24b99c35318cf6419b))


### Refactors

* write jest config in typescript ([#239](https://github.com/anthropics/anthropic-sdk-typescript/issues/239)) ([7c87f24](https://github.com/anthropics/anthropic-sdk-typescript/commit/7c87f242d921adfbd2bb21ed5f2c37ada2043f95))

## 0.11.0 (2023-12-19)

Full Changelog: [v0.10.2...v0.11.0](https://github.com/anthropics/anthropic-sdk-typescript/compare/v0.10.2...v0.11.0)

### Features

* **api:** add messages endpoint with streaming helpers ([#235](https://github.com/anthropics/anthropic-sdk-typescript/issues/235)) ([12b914f](https://github.com/anthropics/anthropic-sdk-typescript/commit/12b914f46f4aa625ff141ec0b6631400d0994f76))
* **client:** support reading the base url from an env variable ([#223](https://github.com/anthropics/anthropic-sdk-typescript/issues/223)) ([5bc3600](https://github.com/anthropics/anthropic-sdk-typescript/commit/5bc3600a487e7ed49d944aaf36a43e0d895e907b))


### Chores

* **ci:** run release workflow once per day ([#232](https://github.com/anthropics/anthropic-sdk-typescript/issues/232)) ([115479f](https://github.com/anthropics/anthropic-sdk-typescript/commit/115479f403838a6d2c81587220029b68a4371c02))
* **deps:** update dependency ts-jest to v29.1.1 ([#233](https://github.com/anthropics/anthropic-sdk-typescript/issues/233)) ([bec6ab1](https://github.com/anthropics/anthropic-sdk-typescript/commit/bec6ab127d9b20071ab673e8e37087a879467b74))
* **deps:** update jest ([#234](https://github.com/anthropics/anthropic-sdk-typescript/issues/234)) ([5506174](https://github.com/anthropics/anthropic-sdk-typescript/commit/5506174092d5248354f3d288c84da5ba4749375c))
* update dependencies ([#231](https://github.com/anthropics/anthropic-sdk-typescript/issues/231)) ([4e34536](https://github.com/anthropics/anthropic-sdk-typescript/commit/4e345362c9002528fb0d95ca739fb8211ab3aec8))
* update prettier ([#230](https://github.com/anthropics/anthropic-sdk-typescript/issues/230)) ([173603e](https://github.com/anthropics/anthropic-sdk-typescript/commit/173603e14fc5fe87c056553ecec3278059fe58d9))


### Documentation

* update examples to show claude-2.1 ([#227](https://github.com/anthropics/anthropic-sdk-typescript/issues/227)) ([4b00d84](https://github.com/anthropics/anthropic-sdk-typescript/commit/4b00d84aee56090b5d576fdff9c3a07386475c72))


### Build System

* specify `packageManager: yarn` ([#229](https://github.com/anthropics/anthropic-sdk-typescript/issues/229)) ([d31dae4](https://github.com/anthropics/anthropic-sdk-typescript/commit/d31dae455d750a61ae3b9a751ab73309b0f87417))

## 0.10.2 (2023-11-28)

Full Changelog: [v0.10.1...v0.10.2](https://github.com/anthropics/anthropic-sdk-typescript/compare/v0.10.1...v0.10.2)

## 0.10.1 (2023-11-24)

Full Changelog: [v0.10.0...v0.10.1](https://github.com/anthropics/anthropic-sdk-typescript/compare/v0.10.0...v0.10.1)

### Chores

* **internal:** remove file import and conditionally run prepare ([#217](https://github.com/anthropics/anthropic-sdk-typescript/issues/217)) ([8ac5c7a](https://github.com/anthropics/anthropic-sdk-typescript/commit/8ac5c7ae63a7aa4262ad95e0f4d6a509428de794))

## 0.10.0 (2023-11-21)

Full Changelog: [v0.9.1...v0.10.0](https://github.com/anthropics/anthropic-sdk-typescript/compare/v0.9.1...v0.10.0)

### Features

* allow installing package directly from github ([#215](https://github.com/anthropics/anthropic-sdk-typescript/issues/215)) ([3de3f1b](https://github.com/anthropics/anthropic-sdk-typescript/commit/3de3f1b8124c110ead3ebedf709f4d5d088230cd))


### Chores

* **ci:** fix publish-npm ([#213](https://github.com/anthropics/anthropic-sdk-typescript/issues/213)) ([4ab77b7](https://github.com/anthropics/anthropic-sdk-typescript/commit/4ab77b7b323f22019193ba4f0a85fc89af193fbf))
* **internal:** don't call prepare in dist ([#216](https://github.com/anthropics/anthropic-sdk-typescript/issues/216)) ([b031904](https://github.com/anthropics/anthropic-sdk-typescript/commit/b031904901a17878545cd8ce5c43f03cd364a8fe))

## 0.9.1 (2023-11-14)

Full Changelog: [v0.9.0...v0.9.1](https://github.com/anthropics/anthropic-sdk-typescript/compare/v0.9.0...v0.9.1)

### Chores

* **ci:** update release-please config ([#206](https://github.com/anthropics/anthropic-sdk-typescript/issues/206)) ([270b0b7](https://github.com/anthropics/anthropic-sdk-typescript/commit/270b0b725ea559ca4616ec8d8bac5a5cde1de0db))
* **docs:** fix github links ([#208](https://github.com/anthropics/anthropic-sdk-typescript/issues/208)) ([b316603](https://github.com/anthropics/anthropic-sdk-typescript/commit/b3166033cffe31f5d11793ddd32e595161f1a2e6))
* **internal:** update APIResource structure ([#211](https://github.com/anthropics/anthropic-sdk-typescript/issues/211)) ([0d6bbce](https://github.com/anthropics/anthropic-sdk-typescript/commit/0d6bbce8ff699b511133ee6bfb72c1244d85eb32))
* **internal:** update jest config ([#210](https://github.com/anthropics/anthropic-sdk-typescript/issues/210)) ([b0c64eb](https://github.com/anthropics/anthropic-sdk-typescript/commit/b0c64eb9531d417f024567a4c74d9dd64743b889))
* **internal:** update tsconfig ([#209](https://github.com/anthropics/anthropic-sdk-typescript/issues/209)) ([81b3e0b](https://github.com/anthropics/anthropic-sdk-typescript/commit/81b3e0b59801f737c6f1783e59eef8c1af77b1ad))

## 0.9.0 (2023-11-05)

Full Changelog: [v0.8.1...v0.9.0](https://github.com/anthropics/anthropic-sdk-typescript/compare/v0.8.1...v0.9.0)

### Features

* **client:** allow binary returns ([#203](https://github.com/anthropics/anthropic-sdk-typescript/issues/203)) ([5983d5e](https://github.com/anthropics/anthropic-sdk-typescript/commit/5983d5e5de327d6835c7baaea022914a101865a2))
* **github:** include a devcontainer setup ([#202](https://github.com/anthropics/anthropic-sdk-typescript/issues/202)) ([ea97913](https://github.com/anthropics/anthropic-sdk-typescript/commit/ea97913a04a508da7704758b78a9b96d097be5a2))


### Chores

* **internal:** update gitignore ([#198](https://github.com/anthropics/anthropic-sdk-typescript/issues/198)) ([3048738](https://github.com/anthropics/anthropic-sdk-typescript/commit/3048738235b9dff9de19aae59ff66487dffb9e8e))
* small cleanups ([#201](https://github.com/anthropics/anthropic-sdk-typescript/issues/201)) ([9f0a73d](https://github.com/anthropics/anthropic-sdk-typescript/commit/9f0a73d794fc110689ce1c67b68d0a68133adb8d))


### Documentation

* document customizing fetch ([#204](https://github.com/anthropics/anthropic-sdk-typescript/issues/204)) ([d2df724](https://github.com/anthropics/anthropic-sdk-typescript/commit/d2df7246ec244f2de73d359ffbff3f88acec781d))
* fix github links ([#200](https://github.com/anthropics/anthropic-sdk-typescript/issues/200)) ([4038acd](https://github.com/anthropics/anthropic-sdk-typescript/commit/4038acd91f4de7c3b20efe7f76523d1e6970f5d9))
* **readme:** mention version header ([#205](https://github.com/anthropics/anthropic-sdk-typescript/issues/205)) ([a8d8f07](https://github.com/anthropics/anthropic-sdk-typescript/commit/a8d8f07f9d4890195847b6ea86eb311e258e655f))

## 0.8.1 (2023-10-25)

Full Changelog: [v0.8.0...v0.8.1](https://github.com/anthropics/anthropic-sdk-typescript/compare/v0.8.0...v0.8.1)

### Bug Fixes

* typo in build script ([#197](https://github.com/anthropics/anthropic-sdk-typescript/issues/197)) ([212e990](https://github.com/anthropics/anthropic-sdk-typescript/commit/212e9903e9b72b3169f450d8ab11ebd384951dba))

## 0.8.0 (2023-10-24)

Full Changelog: [v0.7.0...v0.8.0](https://github.com/anthropics/anthropic-sdk-typescript/compare/v0.7.0...v0.8.0)

### Features

* **client:** adjust retry behavior to be exponential backoff ([#192](https://github.com/anthropics/anthropic-sdk-typescript/issues/192)) ([747afe2](https://github.com/anthropics/anthropic-sdk-typescript/commit/747afe2bdbbe3a5489e9b9bc6ed4fcf2a276e40b))

## 0.7.0 (2023-10-19)

Full Changelog: [v0.6.8...v0.7.0](https://github.com/anthropics/anthropic-sdk-typescript/compare/v0.6.8...v0.7.0)

### Features

* handle 204 No Content gracefully ([#190](https://github.com/anthropics/anthropic-sdk-typescript/issues/190)) ([c8a8bec](https://github.com/anthropics/anthropic-sdk-typescript/commit/c8a8becd127e5275333900c3bb76955605ae0f02))

## 0.6.8 (2023-10-17)

Full Changelog: [v0.6.7...v0.6.8](https://github.com/anthropics/anthropic-sdk-typescript/compare/v0.6.7...v0.6.8)

### Bug Fixes

* import web-streams-polyfill without overriding globals ([#186](https://github.com/anthropics/anthropic-sdk-typescript/issues/186)) ([e774e17](https://github.com/anthropics/anthropic-sdk-typescript/commit/e774e1774642668e080de5233aeaa33cf5f1b3ae))

## 0.6.7 (2023-10-16)

Full Changelog: [v0.6.6...v0.6.7](https://github.com/anthropics/anthropic-sdk-typescript/compare/v0.6.6...v0.6.7)

### Bug Fixes

* improve status code in error messages ([#183](https://github.com/anthropics/anthropic-sdk-typescript/issues/183)) ([7d3bbd4](https://github.com/anthropics/anthropic-sdk-typescript/commit/7d3bbd485c9628bb7c3fb5d1660934198981fcc7))


### Chores

* add case insensitive get header function ([#178](https://github.com/anthropics/anthropic-sdk-typescript/issues/178)) ([13c398d](https://github.com/anthropics/anthropic-sdk-typescript/commit/13c398dee3ff2eaa3b6046630eda9831580348f4))
* **internal:** add debug logs for stream responses ([#182](https://github.com/anthropics/anthropic-sdk-typescript/issues/182)) ([a1fa1b7](https://github.com/anthropics/anthropic-sdk-typescript/commit/a1fa1b7766248f3178cb55ac5342409a57c1dbb8))
* update comment ([#179](https://github.com/anthropics/anthropic-sdk-typescript/issues/179)) ([27a425e](https://github.com/anthropics/anthropic-sdk-typescript/commit/27a425ee64dcdc569b92ac27b501bca0dadf2dea))


### Documentation

* organisation -&gt; organization (UK to US English) ([#185](https://github.com/anthropics/anthropic-sdk-typescript/issues/185)) ([70257d4](https://github.com/anthropics/anthropic-sdk-typescript/commit/70257d43296f5b448b5649a34b67a3a3a26704ab))


### Refactors

* **streaming:** change Stream constructor signature ([#174](https://github.com/anthropics/anthropic-sdk-typescript/issues/174)) ([1951824](https://github.com/anthropics/anthropic-sdk-typescript/commit/195182432c41a2a8a4fc425788267e60f36f5820))
* **test:** refactor authentication tests ([#176](https://github.com/anthropics/anthropic-sdk-typescript/issues/176)) ([f59daad](https://github.com/anthropics/anthropic-sdk-typescript/commit/f59daad06cab4c5df3068ea7f71ecbb20d8af141))

## 0.6.6 (2023-10-11)

Full Changelog: [v0.6.5...v0.6.6](https://github.com/anthropics/anthropic-sdk-typescript/compare/v0.6.5...v0.6.6)

### Chores

* update README ([#173](https://github.com/anthropics/anthropic-sdk-typescript/issues/173)) ([5f50c1b](https://github.com/anthropics/anthropic-sdk-typescript/commit/5f50c1b2f160610c89f158a10d83029c356d925a))

## 0.6.5 (2023-10-11)

Full Changelog: [v0.6.4...v0.6.5](https://github.com/anthropics/anthropic-sdk-typescript/compare/v0.6.4...v0.6.5)

### Features

* **client:** handle retry-after with a date ([#162](https://github.com/anthropics/anthropic-sdk-typescript/issues/162)) ([31bd609](https://github.com/anthropics/anthropic-sdk-typescript/commit/31bd60905858a6532414665a1368ae9f5fd29370))
* **client:** retry on 408 Request Timeout ([#151](https://github.com/anthropics/anthropic-sdk-typescript/issues/151)) ([3523ffe](https://github.com/anthropics/anthropic-sdk-typescript/commit/3523ffe5647448d5a5960b1339c9a17374e85dd5))
* **client:** support importing node or web shims manually ([#157](https://github.com/anthropics/anthropic-sdk-typescript/issues/157)) ([c1237fe](https://github.com/anthropics/anthropic-sdk-typescript/commit/c1237feaea9ca2d244720f2f75e023450a78019f))
* **errors:** add status code to error message ([#155](https://github.com/anthropics/anthropic-sdk-typescript/issues/155)) ([76cf128](https://github.com/anthropics/anthropic-sdk-typescript/commit/76cf128b68f206038945ac4f54f6f50e8a6a2c1b))
* **package:** export a root error type ([#160](https://github.com/anthropics/anthropic-sdk-typescript/issues/160)) ([51d8d60](https://github.com/anthropics/anthropic-sdk-typescript/commit/51d8d60b72fbe99dcb4d5a9ec32abbcb21ba1460))


### Bug Fixes

* **client:** eliminate circular imports, which cause runtime errors in webpack dev bundles ([#170](https://github.com/anthropics/anthropic-sdk-typescript/issues/170)) ([4a86733](https://github.com/anthropics/anthropic-sdk-typescript/commit/4a86733b9d11349fca041683ac9d89685133557d))
* fix namespace exports regression ([#171](https://github.com/anthropics/anthropic-sdk-typescript/issues/171)) ([0689a91](https://github.com/anthropics/anthropic-sdk-typescript/commit/0689a9196619d968870b7fd2e1a0f037a1aee282))
* prevent ReferenceError, update compatibility to ES2020 and Node 18+ ([#169](https://github.com/anthropics/anthropic-sdk-typescript/issues/169)) ([9753314](https://github.com/anthropics/anthropic-sdk-typescript/commit/9753314b7e36a270bb4c29f2981c521ec9c17773))


### Chores

* **internal:** bump lock file ([#159](https://github.com/anthropics/anthropic-sdk-typescript/issues/159)) ([e6030fa](https://github.com/anthropics/anthropic-sdk-typescript/commit/e6030fa915f26569f9c48c478a5e6c01910a6557))
* **internal:** minor formatting improvement ([#168](https://github.com/anthropics/anthropic-sdk-typescript/issues/168)) ([6447608](https://github.com/anthropics/anthropic-sdk-typescript/commit/644760883802bc2769a916fa477f2c6491f018fd))
* **internal:** update lock file ([#161](https://github.com/anthropics/anthropic-sdk-typescript/issues/161)) ([370ce3c](https://github.com/anthropics/anthropic-sdk-typescript/commit/370ce3c34b87591071fefc8b53977078603b6ca4))
* **internal:** update lock file ([#163](https://github.com/anthropics/anthropic-sdk-typescript/issues/163)) ([4a37181](https://github.com/anthropics/anthropic-sdk-typescript/commit/4a37181e0ceada13e3ed61d6df7aa34492dc57a7))
* **internal:** update lock file ([#164](https://github.com/anthropics/anthropic-sdk-typescript/issues/164)) ([939c155](https://github.com/anthropics/anthropic-sdk-typescript/commit/939c155277e67c19f7b2ff956f7cf0d40d4671cd))


### Documentation

* **api.md:** add shared models ([#158](https://github.com/anthropics/anthropic-sdk-typescript/issues/158)) ([33e5518](https://github.com/anthropics/anthropic-sdk-typescript/commit/33e5518bdeca83bbbde0e144e444609f569f1477))
* declare Bun 1.0 officially supported ([#154](https://github.com/anthropics/anthropic-sdk-typescript/issues/154)) ([429d8f4](https://github.com/anthropics/anthropic-sdk-typescript/commit/429d8f44b113a91599f0ebb69128636da82a5050))
* **readme:** remove incorrect wording in opening ([#156](https://github.com/anthropics/anthropic-sdk-typescript/issues/156)) ([01973fe](https://github.com/anthropics/anthropic-sdk-typescript/commit/01973fe50b13ce2981656f8c13603975e7c43efd))

## 0.6.4 (2023-09-08)

Full Changelog: [v0.6.3...v0.6.4](https://github.com/anthropics/anthropic-sdk-typescript/compare/v0.6.3...v0.6.4)

### Features

* **package:** add Bun export map ([#139](https://github.com/anthropics/anthropic-sdk-typescript/issues/139)) ([ba3310d](https://github.com/anthropics/anthropic-sdk-typescript/commit/ba3310d903cd5fda91168266335f4e445e60cad4))


### Bug Fixes

* **client:** fix TS errors that appear when users Go to Source in VSCode ([#142](https://github.com/anthropics/anthropic-sdk-typescript/issues/142)) ([f7bfbea](https://github.com/anthropics/anthropic-sdk-typescript/commit/f7bfbeaa54d364201bbe5cddf3132875ae2a3ccf))
* **client:** handle case where the client is instantiated with a undefined baseURL ([#143](https://github.com/anthropics/anthropic-sdk-typescript/issues/143)) ([10e5203](https://github.com/anthropics/anthropic-sdk-typescript/commit/10e52034990d90dcdaf26672ea384545b88ddf35))
* **client:** use explicit file extensions in _shims imports ([#141](https://github.com/anthropics/anthropic-sdk-typescript/issues/141)) ([10fd687](https://github.com/anthropics/anthropic-sdk-typescript/commit/10fd68742a202c5c0a8b520db190c239dce9b676))
* fix module not found errors in Vercel edge ([#148](https://github.com/anthropics/anthropic-sdk-typescript/issues/148)) ([72e51a1](https://github.com/anthropics/anthropic-sdk-typescript/commit/72e51a170855281a8d099b00c6fb1e9ccb276212))
* **readme:** update link to api.md to use the correct branch ([#145](https://github.com/anthropics/anthropic-sdk-typescript/issues/145)) ([5db78ed](https://github.com/anthropics/anthropic-sdk-typescript/commit/5db78edec4826f86b2fc21ee3f470b49a4987029))


### Chores

* **internal:** export helper from core ([#147](https://github.com/anthropics/anthropic-sdk-typescript/issues/147)) ([7e79de1](https://github.com/anthropics/anthropic-sdk-typescript/commit/7e79de14edeab8110d740e996653e9f9cc2299a4))


### Documentation

* **readme:** add link to api.md ([#144](https://github.com/anthropics/anthropic-sdk-typescript/issues/144)) ([716c9f0](https://github.com/anthropics/anthropic-sdk-typescript/commit/716c9f0714c0e9c26cb6cdcb007457aff1284cf4))

## 0.6.3 (2023-08-28)

Full Changelog: [v0.6.2...v0.6.3](https://github.com/anthropics/anthropic-sdk-typescript/compare/v0.6.2...v0.6.3)

### Bug Fixes

* **types:** improve getNextPage() return type ([#137](https://github.com/anthropics/anthropic-sdk-typescript/issues/137)) ([713d603](https://github.com/anthropics/anthropic-sdk-typescript/commit/713d6032c2c3b3630314a9625a1672147ef19258))


### Chores

* **ci:** setup workflows to create releases and release PRs ([#135](https://github.com/anthropics/anthropic-sdk-typescript/issues/135)) ([56229d9](https://github.com/anthropics/anthropic-sdk-typescript/commit/56229d964733a8b00625dac4ff138b3ade7e4202))

## [0.6.2](https://github.com/anthropics/anthropic-sdk-typescript/compare/v0.6.1...v0.6.2) (2023-08-26)


### Bug Fixes

* **stream:** declare Stream.controller as public ([#132](https://github.com/anthropics/anthropic-sdk-typescript/issues/132)) ([ff33a89](https://github.com/anthropics/anthropic-sdk-typescript/commit/ff33a893747aa708133bab14e97fba34ec776303))


### Refactors

* remove unnecessary line in constructor ([#131](https://github.com/anthropics/anthropic-sdk-typescript/issues/131)) ([dcdf5e5](https://github.com/anthropics/anthropic-sdk-typescript/commit/dcdf5e5183e99ae91d170ca09cc6da5e5637783f))


### Chores

* **internal:** add helper method ([#133](https://github.com/anthropics/anthropic-sdk-typescript/issues/133)) ([4c6950a](https://github.com/anthropics/anthropic-sdk-typescript/commit/4c6950a489b818151127aa1a39c239e4fd58a06e))
* **internal:** export HeadersInit type shim ([#129](https://github.com/anthropics/anthropic-sdk-typescript/issues/129)) ([bcd51bd](https://github.com/anthropics/anthropic-sdk-typescript/commit/bcd51bd12ad0854baf28b59dcada871889032515))

## [0.6.1](https://github.com/anthropics/anthropic-sdk-typescript/compare/v0.6.0...v0.6.1) (2023-08-23)


### Features

* allow a default timeout to be set for clients ([#113](https://github.com/anthropics/anthropic-sdk-typescript/issues/113)) ([1c5b2e2](https://github.com/anthropics/anthropic-sdk-typescript/commit/1c5b2e29926100a6e4a6176f0943e2c98991175d))
* **client:** improve compatibility with Bun ([#119](https://github.com/anthropics/anthropic-sdk-typescript/issues/119)) ([fe4f5d5](https://github.com/anthropics/anthropic-sdk-typescript/commit/fe4f5d5e35e35cab2a62388eb595519e9c14635c))
* **docs:** add documentation to the client constructor ([#118](https://github.com/anthropics/anthropic-sdk-typescript/issues/118)) ([79303f9](https://github.com/anthropics/anthropic-sdk-typescript/commit/79303f9c46a8248abd05fedbedbbed6e735c046d))
* **types:** export RequestOptions type ([#127](https://github.com/anthropics/anthropic-sdk-typescript/issues/127)) ([9769751](https://github.com/anthropics/anthropic-sdk-typescript/commit/9769751b84853822e3e6596110ecb2c367f07438))
* **types:** remove footgun with streaming params ([#125](https://github.com/anthropics/anthropic-sdk-typescript/issues/125)) ([3ed67b6](https://github.com/anthropics/anthropic-sdk-typescript/commit/3ed67b670bae14bc586df224aa57dd4dfa6e71f5))


### Bug Fixes

* **client:** fix TypeError when a request gets retried ([#117](https://github.com/anthropics/anthropic-sdk-typescript/issues/117)) ([0ade979](https://github.com/anthropics/anthropic-sdk-typescript/commit/0ade979a322c07f9a8f5322407b38352fe99b3ce))
* **core:** fix navigator check for strange environments ([#124](https://github.com/anthropics/anthropic-sdk-typescript/issues/124)) ([c783604](https://github.com/anthropics/anthropic-sdk-typescript/commit/c7836040017d5ce35204c07be0b018e87e827fdb))
* **types:** add catch-all overload to streaming methods ([#123](https://github.com/anthropics/anthropic-sdk-typescript/issues/123)) ([7c229a2](https://github.com/anthropics/anthropic-sdk-typescript/commit/7c229a24e6751bad22acb8c544113713140120fd))


### Documentation

* **readme:** fix typo ([#121](https://github.com/anthropics/anthropic-sdk-typescript/issues/121)) ([c5dbc3f](https://github.com/anthropics/anthropic-sdk-typescript/commit/c5dbc3fe89c84a728b6a4d7a4f6eadb228ac5688))


### Chores

* assign default reviewers to release PRs ([#115](https://github.com/anthropics/anthropic-sdk-typescript/issues/115)) ([1df3965](https://github.com/anthropics/anthropic-sdk-typescript/commit/1df3965a10256d30f8ce2af8d9890a26522117a9))
* **internal:** add missing eslint-plugin-prettier ([#122](https://github.com/anthropics/anthropic-sdk-typescript/issues/122)) ([66bede0](https://github.com/anthropics/anthropic-sdk-typescript/commit/66bede0ae3ed7b5baa002bbb0c87b4156306f982))
* **internal:** fix error happening in CloudFlare pages ([#116](https://github.com/anthropics/anthropic-sdk-typescript/issues/116)) ([b0dc7b3](https://github.com/anthropics/anthropic-sdk-typescript/commit/b0dc7b3b14520ce1f66c2b9d6a0f5aae4028985b))
* **internal:** minor reformatting of code ([#120](https://github.com/anthropics/anthropic-sdk-typescript/issues/120)) ([4bcaf9e](https://github.com/anthropics/anthropic-sdk-typescript/commit/4bcaf9e30a312284cb22c2084e8242ad7d181ba8))

## [0.6.0](https://github.com/anthropics/anthropic-sdk-typescript/compare/v0.5.10...v0.6.0) (2023-08-12)


### Features

* **client:** add support for accessing the raw response object ([#105](https://github.com/anthropics/anthropic-sdk-typescript/issues/105)) ([c86b059](https://github.com/anthropics/anthropic-sdk-typescript/commit/c86b0593a630f3adafc5c329019ea7028b6a41cd))
* **client:** detect browser usage ([#101](https://github.com/anthropics/anthropic-sdk-typescript/issues/101)) ([f4cae3f](https://github.com/anthropics/anthropic-sdk-typescript/commit/f4cae3f63c2e65e087a7bf27dac1eeb8200e0a36))
* **types:** improve streaming params types ([#102](https://github.com/anthropics/anthropic-sdk-typescript/issues/102)) ([cdf808c](https://github.com/anthropics/anthropic-sdk-typescript/commit/cdf808ca2a18cd744a5d1840e5e2adb3015e8d1d))


### Documentation

* **readme:** minor updates ([#107](https://github.com/anthropics/anthropic-sdk-typescript/issues/107)) ([406fd97](https://github.com/anthropics/anthropic-sdk-typescript/commit/406fd97d4cee0dd363ad548c9a251f78091a70e3))
* **readme:** remove beta status + document versioning policy ([#100](https://github.com/anthropics/anthropic-sdk-typescript/issues/100)) ([e9ef3d2](https://github.com/anthropics/anthropic-sdk-typescript/commit/e9ef3d21a25e355d8bf94b7a941ad82ec5eafec8))


### Chores

* **docs:** remove trailing spaces ([#108](https://github.com/anthropics/anthropic-sdk-typescript/issues/108)) ([4ba2c6f](https://github.com/anthropics/anthropic-sdk-typescript/commit/4ba2c6f181521ed9a60ed45c35d2276129cd7a0b))
* **internal:** conditionally include bin during build output ([#109](https://github.com/anthropics/anthropic-sdk-typescript/issues/109)) ([58ac305](https://github.com/anthropics/anthropic-sdk-typescript/commit/58ac305d752d6b5c378f91b988ddfb97231c003c))
* **internal:** fix deno build ([#98](https://github.com/anthropics/anthropic-sdk-typescript/issues/98)) ([f011e04](https://github.com/anthropics/anthropic-sdk-typescript/commit/f011e041f2f9cabb12951013825c0f0a2a569053))
* **internal:** remove deno build ([#103](https://github.com/anthropics/anthropic-sdk-typescript/issues/103)) ([9af1527](https://github.com/anthropics/anthropic-sdk-typescript/commit/9af152707a9bcf3027afc64f027566be25da2eb9))


### Refactors

* **client:** remove Stream.toReadableStream() ([#110](https://github.com/anthropics/anthropic-sdk-typescript/issues/110)) ([c370412](https://github.com/anthropics/anthropic-sdk-typescript/commit/c37041285ed9cccf6d980a953e14ffd4006a8acc))

## [0.5.10](https://github.com/anthropics/anthropic-sdk-typescript/compare/v0.5.9...v0.5.10) (2023-08-01)


### Refactors

* create build for deno.land ([#93](https://github.com/anthropics/anthropic-sdk-typescript/issues/93)) ([2ea741a](https://github.com/anthropics/anthropic-sdk-typescript/commit/2ea741a4d4a3123b2eaafb87b73d7884c69ae23b))


### Documentation

* **readme:** add token counting reference ([#94](https://github.com/anthropics/anthropic-sdk-typescript/issues/94)) ([2c6a699](https://github.com/anthropics/anthropic-sdk-typescript/commit/2c6a699d499a3468fc4312a6b6c9493ffd1806a2))


### Chores

* **internal:** allow the build script to be run without yarn installed ([#91](https://github.com/anthropics/anthropic-sdk-typescript/issues/91)) ([9bd2b28](https://github.com/anthropics/anthropic-sdk-typescript/commit/9bd2b2871ca8a3b5f2466a904153d5c234094372))
* **internal:** fix deno build ([#96](https://github.com/anthropics/anthropic-sdk-typescript/issues/96)) ([3fdab4e](https://github.com/anthropics/anthropic-sdk-typescript/commit/3fdab4e33b4c8668d17b8cddabbb09a22adf4124))

## [0.5.9](https://github.com/anthropics/anthropic-sdk-typescript/compare/v0.5.8...v0.5.9) (2023-07-29)


### Bug Fixes

* **client:** handle undefined process in more places ([#87](https://github.com/anthropics/anthropic-sdk-typescript/issues/87)) ([d950c25](https://github.com/anthropics/anthropic-sdk-typescript/commit/d950c25469a6c6b0dd3cfecd282db078826366ba))
* **examples:** avoid swallowing errors in example scripts ([#82](https://github.com/anthropics/anthropic-sdk-typescript/issues/82)) ([b27cfe9](https://github.com/anthropics/anthropic-sdk-typescript/commit/b27cfe9323bce983bb49f57dece98f1d9e507034))
* fix undefined message in errors ([#86](https://github.com/anthropics/anthropic-sdk-typescript/issues/86)) ([5714a14](https://github.com/anthropics/anthropic-sdk-typescript/commit/5714a14d9af282a3d308b8694e6e03309d4b5642))


### Chores

* **internal:** minor refactoring of client instantiation ([#88](https://github.com/anthropics/anthropic-sdk-typescript/issues/88)) ([2c53e1c](https://github.com/anthropics/anthropic-sdk-typescript/commit/2c53e1ca28a444a48e5f1041d9eb9077608b3fc7))


### Refactors

* use destructuring arguments in client constructor and respect false values ([#89](https://github.com/anthropics/anthropic-sdk-typescript/issues/89)) ([8d4c686](https://github.com/anthropics/anthropic-sdk-typescript/commit/8d4c6860273bbd16027023700d521a5e48db76f7))

## [0.5.8](https://github.com/anthropics/anthropic-sdk-typescript/compare/v0.5.7...v0.5.8) (2023-07-22)


### Features

* **streaming:** make requests immediately throw an error if an aborted signal is passed in ([#79](https://github.com/anthropics/anthropic-sdk-typescript/issues/79)) ([5c86597](https://github.com/anthropics/anthropic-sdk-typescript/commit/5c865979a21d18db87df43a9bdb27b701815f4bb))

## [0.5.7](https://github.com/anthropics/anthropic-sdk-typescript/compare/v0.5.6...v0.5.7) (2023-07-19)


### Features

* add flexible enum to model param ([#73](https://github.com/anthropics/anthropic-sdk-typescript/issues/73)) ([a6bbcad](https://github.com/anthropics/anthropic-sdk-typescript/commit/a6bbcadb447060f3c2e60881d31d7b7fb7a50512))
* **client:** export ClientOptions interface ([#75](https://github.com/anthropics/anthropic-sdk-typescript/issues/75)) ([0315ce1](https://github.com/anthropics/anthropic-sdk-typescript/commit/0315ce170db463ad900384ab7e4f62885cb471a2))
* **deps:** remove unneeded qs dep ([#72](https://github.com/anthropics/anthropic-sdk-typescript/issues/72)) ([0aea5a6](https://github.com/anthropics/anthropic-sdk-typescript/commit/0aea5a6f4852f351ecbe9f46d6857a6fafc7e864))


### Bug Fixes

* **client:** fix errors with file uploads in the browser ([#76](https://github.com/anthropics/anthropic-sdk-typescript/issues/76)) ([ac48fa7](https://github.com/anthropics/anthropic-sdk-typescript/commit/ac48fa72bb764b2abed95f200bc658f65725e2b3))
* fix error in environments without `TextEncoder` ([#70](https://github.com/anthropics/anthropic-sdk-typescript/issues/70)) ([5b78e05](https://github.com/anthropics/anthropic-sdk-typescript/commit/5b78e0586fd351258ccc05c8ba89a2ba66681b0d))
* fix export map order ([#74](https://github.com/anthropics/anthropic-sdk-typescript/issues/74)) ([51e70cb](https://github.com/anthropics/anthropic-sdk-typescript/commit/51e70cb9b55128d4de1b0597fad475d0f4bc836c))

## [0.5.6](https://github.com/anthropics/anthropic-sdk-typescript/compare/v0.5.5...v0.5.6) (2023-07-15)


### Bug Fixes

* fix errors with "named" client export in CJS ([#67](https://github.com/anthropics/anthropic-sdk-typescript/issues/67)) ([08ef69c](https://github.com/anthropics/anthropic-sdk-typescript/commit/08ef69cca87bbdf82440d163611f45e04e894234))

## [0.5.5](https://github.com/anthropics/anthropic-sdk-typescript/compare/v0.5.4...v0.5.5) (2023-07-13)


### Features

* **client:** add support for passing a `signal` request option ([#55](https://github.com/anthropics/anthropic-sdk-typescript/issues/55)) ([09604e9](https://github.com/anthropics/anthropic-sdk-typescript/commit/09604e9990e13dd703f4bcfd0a241b8ec2ebbc71))


### Bug Fixes

* **streaming:** do not abort successfully completed streams ([#53](https://github.com/anthropics/anthropic-sdk-typescript/issues/53)) ([950dd49](https://github.com/anthropics/anthropic-sdk-typescript/commit/950dd4930429010d89ae31eef9ebb193be9517ad))


### Documentation

* **examples:** bump model to claude-2 in example scripts ([#57](https://github.com/anthropics/anthropic-sdk-typescript/issues/57)) ([f85c05d](https://github.com/anthropics/anthropic-sdk-typescript/commit/f85c05d49a7a9db1deb8eed9124934da763b721b))
* **readme:** improvements to formatting code snippets ([#58](https://github.com/anthropics/anthropic-sdk-typescript/issues/58)) ([67bae64](https://github.com/anthropics/anthropic-sdk-typescript/commit/67bae64d5388e7e71ea3a891b3579c072b743f38))


### Chores

* **internal:** add helper function for b64 ([#62](https://github.com/anthropics/anthropic-sdk-typescript/issues/62)) ([04e303c](https://github.com/anthropics/anthropic-sdk-typescript/commit/04e303c5cc7b14a862b81379d547b3dc6e908720))
* **internal:** let `toFile` helper accept promises to objects with name/type properties ([#63](https://github.com/anthropics/anthropic-sdk-typescript/issues/63)) ([93f9af2](https://github.com/anthropics/anthropic-sdk-typescript/commit/93f9af29a91cfced533d309d1816c58bc2efa355))
* **internal:** remove unneeded type var usage ([#59](https://github.com/anthropics/anthropic-sdk-typescript/issues/59)) ([42fc4a9](https://github.com/anthropics/anthropic-sdk-typescript/commit/42fc4a90cc267f077b26d2bafebe487a74cae067))

## [0.5.4](https://github.com/anthropics/anthropic-sdk-typescript/compare/v0.5.3...v0.5.4) (2023-07-11)


### Features

* **api:** reference claude-2 in examples ([#50](https://github.com/anthropics/anthropic-sdk-typescript/issues/50)) ([7c53ded](https://github.com/anthropics/anthropic-sdk-typescript/commit/7c53ded6b7f5f3efec0df295181f18469c37e09d))
* **client:** support passing a custom `fetch` function ([#46](https://github.com/anthropics/anthropic-sdk-typescript/issues/46)) ([7d54366](https://github.com/anthropics/anthropic-sdk-typescript/commit/7d54366fcefa0267e831a0cca4d10c9a146d9f6c))


### Bug Fixes

* **client:** properly handle multi-byte characters in Content-Length ([#47](https://github.com/anthropics/anthropic-sdk-typescript/issues/47)) ([8dfff26](https://github.com/anthropics/anthropic-sdk-typescript/commit/8dfff2691a3ebd5721462c055d8da638ac77e571))


### Refactors

* **streaming:** make response body streaming polyfill more spec-compliant ([#44](https://github.com/anthropics/anthropic-sdk-typescript/issues/44)) ([047d328](https://github.com/anthropics/anthropic-sdk-typescript/commit/047d328cb0968fb1926e41326d35b595ba3fb3bc))
