# Working in this repository

Context for contributors (human or AI) on how this repository is put together, plus the things reviews most often come back to.

## This repository's own rules

The generator writes the rest of this file. Rules about this repository's hand-written code go in this section, and a change anywhere else in the file belongs in the generator.

### Overview

- The official TypeScript SDK for the Claude API (`@anthropic-ai/sdk`). Hand-written helpers, streams, tool runners, credentials, and middleware sit on top of the generated code. The platform clients live in `packages/{aws,bedrock,foundry,google-cloud,vertex}-sdk` and are released as separate packages.
- `src/helpers/` and `src/tools/` are hand-written, like `src/lib/` and `examples/`. The generator never touches them.
- In `packages/`, the generator writes each package's `src/`, most of its tests, its `package.json`, and its build files (`build`, `tsc-multi.json`, the `tsconfig*.json` files, `vitest.config.mts`, and `tests/vitest-globals.d.ts`).
- `stream()`, `parse()`, and `toolRunner()` in `src/resources/beta/messages/messages.ts` are hand-written.
- Each package has its own `CHANGELOG.md`, so a PR adds its line to the changelog of the package it changes.
- Describe a public type change in its doc comment and in its changelog line.

### Build, test, lint

- The repository is a single pnpm workspace (`pnpm-workspace.yaml`). Only the root `package.json` pins `packageManager`.
- `./scripts/test` runs vitest at the root and then in each platform package. Extra arguments go to the root run only, so `./scripts/test tests/lib/parser.test.ts` narrows that run and the platform packages' suites still follow.
- Tests talk to the mock server, a mocked `fetch`, or recorded fixtures. Tests that do call a real endpoint, such as `packages/google-cloud-sdk/tests/live.test.ts`, are skipped unless `ANTHROPIC_LIVE=1` is set.
- `pnpm test:ecosystem` runs `ecosystem-tests/cli.mts` against real runtimes and bundlers, including Deno, Bun, Cloudflare Workers, edge, browsers, and TypeScript 5.0. Mark a project `knownFailure` only when its fix is already tracked.
- `toolUseBlock` is kept as a `@deprecated` alias for `toolUse`. `unrestrictedPaths` on the environment worker throws when it's passed, because its old behavior can't be honored at all.
- `zod` is an optional peer dependency, because callers pass their own zod schemas to the helpers, so the SDK has to use the caller's copy of the library.

### Runtimes and bundling

- Every value export of a hand-written browser shim throws `<exportName> requires Node.js or a Node-compatible runtime`.
- A new Node-only subpath needs an entry in the `browser` field and in the hardcoded list in `scripts/utils/postprocess-files.cjs`. It also needs runtime and type-level parity tests, like `tests/tools/node-browser-stub.test.ts`.
- A `helpers/beta/<name>` subpath is a flat `src/helpers/beta/<name>.ts`, because the wildcard export doesn't resolve a directory.

### Code organization

- Hand-written features live in `src/lib/` (streams, tool runners, middleware, credentials, sessions, environments), `src/helpers/` and `src/helpers/beta/`, and `src/tools/`.
- Every `packages/*/src/internal` is a symlink to `src/internal`, so code in `src/internal/` can't import from `src/resources/` or `src/lib/`. Otherwise the platform packages fail to build.
- The hand-written primitives in `src/internal/utils/` are `backoff`, `async-queue`, `promise`, and `abort`.
- `Messages.BetaToolRunner` and `client.beta.messages.toolRunner()` show how a helper class hangs off the resource that creates it.
- Beta helpers are prefixed `beta` and live in `src/helpers/beta/` (`betaZodTool`, `betaTool`). GA helpers stay in `src/helpers/`.
- Cross-cutting behavior goes in middleware or request options, not in `xWithY` method variants. That way `create`, `stream`, and `toolRunner` all get it.
- Helpers that make requests accept `requestOptions`, and tag their requests with `helperHeader(...)` from `src/internal/stainless-helper-header.ts`.
- `options.headers` is merged last, so an explicit `anthropic-beta` header from the caller wins. `parse` adds `structured-outputs-2025-12-15` itself.
- A platform client keeps its own state in private fields, and carries that state into copies through its `withOptions` override. A resource the platform doesn't serve is a getter that throws.
- A platform client rejects a first-party credential option it doesn't authenticate with. Its constructor starts with `rejectUnsupportedCredentials` from `src/internal/utils/values.ts`, and names the ones it accepts, so a new one is rejected until the client opts in. That covers `withOptions` too, because the base `withOptions` runs the constructor again. `AnthropicAws` takes an `authToken`, which the environment helpers pass, and signs instead of sending it. `apiKey: null` never reads the platform's key variable.
- Hand-written unions that shadow generated ones, such as `TracksToolInput`, have to be updated when the spec adds a member.
- Say in `src/_vendor/<name>/README.md` where vendored code came from and what changed locally.

### Errors

- Credentials, a workspace ID, or a project that can't be resolved from the options and the environment throw `AnthropicError`, and a token exchange that the token endpoint refuses throws `WorkloadIdentityError`. One that loses its connection throws `APIConnectionError`, like any other request.
- The client rejects more than one of `apiKey`, `authToken`, `credentials`, `config`, and `profile` with a `TypeError`.
- The fix that error text names can be the beta string or the replacement option.
- Throw a typed error for content the SDK can't convert, so the caller can catch it (`UnsupportedMCPValueError`). Don't quietly turn it into text.
- In middleware, log through `ctx.logger`. A deprecation message starts with `Anthropic:`.

### Common mistakes

- **Dropping a new `message_delta` field.** `MessageStream` and `BetaMessageStream` are the accumulators. The tripwires are the `Record<keyof …, true>` constants in `tests/api-resources/MessageStream.test.ts` and `tests/api-resources/BetaMessageStream.test.ts`.
- **Hand-listing generated fields where a missed member would cause a bug, with no tripwire.** The existing tripwires are the stream-test constants above and `tests/lib/TracksToolInput.test.ts`.
- **Fixing one stream and not the other.** `MessageStream` and `BetaMessageStream` are parallel. Report a stream error only through `#handleError`.
- **Throwing on an unknown union member.** Handle the known cases in a `switch`. Where a missed member would cause a bug, end it with `default: checkNever(value)` from `src/internal/utils/values.ts`. `checkNever` takes a `never`, so it stops compiling when a known member is unhandled, and it does nothing at runtime.
- **Validating what the API validates.** Don't re-validate the tool input the model sent against its schema. A path outside the working directory is something the API never sees, so a client-side check covers it. `AgentToolContext.maxFileBytes` is a configurable cap.
- **Retry loops that differ from the client.** Randomize delays with `jitter`, and cap them with `backoff` or `Math.min`.
- **Leaking through abort listeners.** `makeCleanup` in `src/internal/request-signal.ts` builds its listener in a separate function, as `_makeAbort` does. Link controllers with `linkAbort`, and call the cleanup function it returns.

### Style notes

- Don't pluralize "middleware": a list of them is still `middleware`, as in the client's `middleware` option and `applyMiddleware`, never `middlewares`.
- Names use API terms (`tool`, `input_schema`, `run`).
- Date-suffix a factory for a versioned tool (`betaAgentToolset20260401`).

### Tests

- Platform-package tests live in `packages/<name>-sdk/tests/`.
- Tool-runner end-to-end tests replay decompressed `nock` fixtures from `tests/lib/tools/nockFixtures/`. They only reach the real API when `NOCK_RECORD=true` re-records them.

## Rules every generated repository shares

These rules don't depend on the language. The SDKs for this API in other languages carry the same text.

### Generated and hand-written code

- Most of this repository is generated from the OpenAPI spec, and hand-written code sits on top. Generated files carry no marker comment, and hand-written methods, imports, and whole blocks sit inside many of them. So a file's location doesn't tell you who owns a given line.
- Check whether a line is generated before you change it. A commit the generator produced carries a `Stainless-Generated-From: <sha>` trailer, and a hand-written commit has none. The SHA is the generator's own output for that commit, with no hand-written code in it. Find the latest one with `git log -1 --grep='^Stainless-Generated-From: ' --format='%(trailers:key=Stainless-Generated-From,valueonly)'`, fetch it with `git fetch origin <sha>`, and diff a file against it with `git diff <sha> -- <path>`. Lines that appear only on your side are hand-written. If the line you want to change is in the generated commit, the fix probably belongs in the generator.
- New generator output is merged with hand edits, so an edit to a generated file survives regeneration but can conflict with it. What matters is where the lines go, not how many there are. Changing lines the generator writes, such as a method's parameters or how it builds the request, is likely to conflict the next time the spec changes. Adding lines of your own, such as a new file, a new method, or a block in a method body, is usually fine, even a large one.
- When you resolve a conflict with a codegen push, don't bring back code the generator removed.
- Fix generator-owned behavior in the generator or the spec. If a local patch has to land first, say in the PR that the real fix is upstream. A real response the generated types can't represent (a missing field, an unknown enum member, a nullability mismatch) is a spec bug. Broken generated plumbing (request building, retries, SSE decoding, serialization) is a generator bug.
- The generator also writes `REVIEW.md`, and all of this file except "This repository's own rules".
- The generator writes workflows under `.github/workflows` as well. Avoid editing one, because a change tends to conflict with the next codegen push.
- Don't add a comment that marks code as hand-written or as generated. Remove one from a block you are already editing.
- Don't commit `.stats.yml`, `scripts/mock-spec.json.gz`, or any other file only the generator writes. They conflict with the next codegen push.

### Branches

- PRs target the repository's default branch. In the public repository that is `main`. Elsewhere, don't assume its name (`gh repo view --json defaultBranchRef` shows it).
- Rebase onto the current base before you ask for review. A stale base shows up as unrelated changed files.

### Running the checks

- `./scripts/lint` and `./scripts/test` are what CI runs, so run them before you push.
- It is fine to call the tools behind `./scripts/lint` and `./scripts/test` directly for a quick, targeted check while you work.
- Where `./scripts/mock` exists, `./scripts/test` starts a mock API server on port 4010, unless one is already up or `TEST_API_BASE_URL` is set. The mock server needs Node.
- `./scripts/mock` runs the mock server on its own. It serves `scripts/mock-spec.json.gz` unless you pass a spec path or URL, and `--daemon` runs it in the background.
- Nothing in a default run calls a real endpoint. A test that does is skipped unless an environment variable turns it on.
- Rarely silence a checker. A suppression usually means the code is doing something wrong, so fix the code or its types first. One that stays names its rule and has an obvious reason.

### Design

- Ask how the repository already does it. A new sibling follows the shape of the existing ones. Extend a shared helper rather than writing a copy in a feature's folder.
- Inline a helper that has one caller. When you extract a helper, move every existing caller to it in the same PR.
- Prefer generated types to hand-written copies. Where this language generates constants, use them instead of string literals.
- Prefer code that passes through what it doesn't handle, so that it needs no complete list of generated fields, variants, or names. A list needs a tripwire test (see Tests) only where a missed member would cause a bug, such as a new field dropped quietly.
- Add a cache only for a cost you have measured, and give the number in the PR.
- Type safety comes first. Going around the type system is occasionally necessary, but it is usually a sign that something should be restructured.
- Name things for what they mean, not how they are built.
- Order a file by importance. What a reader came for goes at the top, and small internal helpers go at the bottom.

### Comments and docs

- Write no comment by default. When one is needed, keep it to a line or two that states a non-obvious why. Prefer a clearer name to a comment.
- Never restate the code, narrate its history, record tracked work, or note what another SDK does.
- Public API gets a doc comment. Update it, and any Markdown guide that covers the feature, when the behavior changes.
- Don't add documentation to `README.md`, or links to individual docs pages or to Markdown guides in the repository. Its only documentation link is the one to the docs site, and documentation goes there.
- Check a claim such as "the API rejects X" against the official API docs before you write it in a comment, an error message, or a PR. A third-party page or a bug report isn't a source.

### Tests

- A behavior change comes with a test that fails before it and passes after. Test both sides of a guard, and check that the setup really reaches the path in the test's name.
- Test behavior through the public API with HTTP mocked. For code that shapes a request, assert on the wire request: method, path, headers, and body.
- The generated tests for API methods only check shapes against the mock server. A behavior test for hand-written code goes in a hand-written file.
- Cover every copy of logic that exists more than once.
- Build fixtures from what the server sends. Keep keys and IDs in them obviously fake.
- In a stream fixture, leave out a key the server omits rather than setting it to `null`.
- Cases that differ only in input share one parameterized test.
- A test that changes an environment variable or other process state puts it back.
- A tripwire test asserts no behavior. It compares a hand-written list with the generated type the list was derived from, and fails when the spec changes one without the other. Its failure message or comment names the hand-written code to update.
- The compiler or type checker can be the tripwire. A list that it already checks against the generated type needs no test.
- Tripwires are a stopgap. The goal is for the generator to emit anything that depends on generated output, and each tripwire goes away once it does.

### Commits and pull requests

- Commit subjects and PR titles follow Conventional Commits (`feat(scope):`, `fix(scope):`, `chore`, `docs`). A `!` or a `BREAKING CHANGE:` footer marks the release as breaking (a major version, or a minor one below 1.0). Only a maintainer adds one.
- If `.version-manifest.json` exists, every PR adds a changelog entry or carries the `skip-changelog` label, and CI fails it otherwise. An entry is a new file in `.changelog/`, the directory beside `CHANGELOG.md`, under any name such as `close-socket.md`. Its first line is a Conventional Commits subject such as `fix(client): close the socket on timeout`. What users need beyond that, such as migration notes, goes in a body: a blank line, then any Markdown. A footer in the body has no effect, so only a `!` marks an entry as breaking. Release automation moves the entry into `CHANGELOG.md` when it sets the version, with the body under the subject's line, so don't edit `CHANGELOG.md` by hand. If that manifest doesn't exist, release automation writes `CHANGELOG.md` and the version files from the commit subjects, and a manual edit is overwritten or conflicts with the release PR.
- Either way, release automation writes the version, so don't edit it by hand. Where PRs add entries, a maintainer sets the version of the next release by adding the file `.changelog/version`. It holds one line, a version higher than the current one, such as `2.0.0`. A PR that adds only that file needs no entry.
- Where PRs add entries and `.version-manifest.json` lists several packages, each package has its own `CHANGELOG.md` and `.changelog/`, and a PR adds an entry to every package it changes. A release leaves out a package whose `.changelog/` holds no file, so a change merged with `skip-changelog` ships only once another change has added an entry for that package.
- An entry's type is one of `feat`, `fix`, `perf`, `revert`, `chore`, `docs`, `style`, `refactor` and `build`. `test` and `ci` are hidden commit types, so CI fails a PR whose entry has one, with or without a `!`. Where release automation writes `CHANGELOG.md` from commit subjects, `release-please-config.json` lists the commit types, and a subject with no type doesn't reach the changelog.
- A change users will notice gets a changelog note, even when it fixes a bug, so don't give it a hidden commit type. Rejecting input that used to be accepted is one such change, and so is a different error type.
- Make one logical change per PR. Unrelated fixes, formatting churn, and incidental lockfile changes go elsewhere. Split a large feature into stacked PRs.
- When you replace a PR, close the old one with a link to the new one.
- Port a behavior change to the other SDKs and link the sibling PRs, or say why it is specific to this language.
- A PR description says what was wrong, with a short before and after, what changed, and how you know it works.
- It lists every new public name, parameter, and option. It calls out behavior changes, wire-level changes, breaks in hand-written API, divergence from the other SDKs, and anything you could not verify.
- Update the description when a later commit changes the scope.

## Rules every client library shares

These rules are about the design of a client library. They don't depend on the language either. A helper, below, is hand-written public code built on the generated client.

### Public API and compatibility

- Anything a user can reach without going through a private or internal name is public, documented or not. So new things start private, and are made public on purpose.
- Don't make something public unless users need it. Every public name has to be supported from then on. A helper, constant, or option stays private when only the SDK uses it, even if exposing it would be convenient.
- Runtime behavior is the contract. A runtime change users could depend on is breaking even when no signature changes, and no check sees it.
- With a new feature switched off, nothing changes: the requests, the responses, and the errors are the same as before the feature existed.
- New implicit behavior ships with a way to turn it off.
- A rename or removal keeps the old name as a deprecated alias. A behavior change users could depend on waits for a deprecation cycle or the next breaking release (a major version, or a minor one below 1.0).
- Retiring an option before a breaking release means keeping it working, marking it deprecated the way this language does, and removing it at the next one. Fail when it's passed only if the old behavior can't be honored at all.
- A deprecation names the replacement.
- Don't ship a deprecated alias for something that was never released. Rename it.
- A breaking release is rare and a maintainer's call. A small, technically breaking change doesn't warrant one. Describe the compatibility impact in the PR instead of asking for one.
- Where CI runs `detect-breaking-changes`, it checks the generated tests from a base against your branch. The base is the `breaking-change-baseline` tag when the repository has one, otherwise `main`. Where the repository also keeps a separate branch for the next release, a branch with commits of its own uses the commit where it left that branch instead, so a break that is already there doesn't fail it. If one of the branch's own commits has a `breaking-change-baseline-<name>` tag, that commit is the base. With neither a tag nor `main`, the job skips.
- Where CI runs `detect-breaking-changes`, it misses most breaks in hand-written API, and all changed defaults and newly rejected inputs. Call those out yourself.
- If your PR targets a branch other than the one for the next release and `detect-breaking-changes` fails the same way there, the break comes from that branch.
- Avoid a new runtime dependency unless it's absolutely necessary. An optional integration doesn't add its dependency for users who don't use it.
- Where an optional dependency can be missing at runtime, the code that needs it fails with an error that names the package to install.

### Options

- There is one way to do each thing. Don't add a second option or function that does what an existing one already does.
- An option name can't change after release, so get it reviewed before the helper ships.
- If two settings can contradict each other, look for one setting with more values that removes that state.
- An on/off option accepts both values, so that a caller can turn a client-level setting off for one request.
- The environment never overrides a value the caller set on purpose, unless the caller asks it to.
- The doc comment of an option that has a default says what the default is.

### Requests and responses

- Send what the caller passed. Don't hoist, merge, reorder, default, or drop parts of a request the caller built.
- Let the API validate. It rejects media types, lengths, and formats it doesn't support, and the caller gets an actionable error. A client-side check is for something the API never sees, such as the size of a local file. If the client needs a cap for its own safety, make the cap configurable.
- Parse, don't validate. Leave type checking to the language's type checker, and don't reject a response the SDK could hand to the user. Check a value's type at runtime only where the code can't go on without knowing it, such as an error code that must be a string to dispatch on. Otherwise pass the value along as-is, whether it came from the API, including a model's tool input, or from a caller whose types cover it, even in a language that doesn't enforce types. A clearer error for a value that would fail anyway isn't a reason.
- Before you add a runtime type check, such as `typeof`, `isinstance`, `is_a?`, `respond_to?`, `instanceof`, `is_string`, or a helper that takes an untyped value and narrows it, find what real input reaches it and whether the rest of the SDK checks the same value, and name both in the PR description. Being more idiomatic or more robust isn't a reason, and neither is a review bot's finding.
- The two rules above don't cover a `null` check on an optional value, a value that decides a security or permission question, a tool runner parsing a model's tool input into the tool's declared type, or reading into an error body that may not be an object, where that read would otherwise throw, though the fields it reads still pass through as-is.
- Never fail on data this version doesn't recognize. The API adds enum members, union variants, and fields, and a new one has to flow through the user's process. Handle the cases you know and pass the rest through untouched, above all in streaming and middleware code, where a failure tears down the caller's response.
- A permission or security decision is the exception. It treats an unrecognized value as a denial.
- When API output goes into a new request, carry the raw data across. Rebuilding it from typed properties drops whatever this version doesn't model.
- Don't send `null` for a value you mean to omit. Leave the key out, because the API can treat the two differently.
- An empty list is a real value. Don't treat it as absent.
- A helper never changes a list or map the caller passed. Copy it first.
- A header that holds a list is appended to and de-duplicated, not overwritten.
- A header that holds one value is replaced, not appended to, so that it is never sent twice.
- A retry loop in a helper follows the client's rules: 408, 409, 429, and 5xx are retryable, delays have jitter, and delays are capped.

### Errors

- A failure a caller may want to handle separately has a type or value they can match on, following this SDK's existing error design.
- Reuse the existing error types before you add one. A family of related failures can have its own type.
- Generated code maps a response to an error, by its HTTP status and, where the spec declares error codes, by its code. A code this version doesn't know gets the error for its status. Leave that mapping to it.
- The error for a status or a code is generated from the spec, so don't hand-write one. A new one is a spec change.
- Keep the original error as the cause.
- Error text is actionable. It names the option, where its value came from, and the fix. Each failed check has its own message, with the actual value in it unless that value is a secret.
- Two options that conflict are an error, not a warning. Rejecting an option the SDK used to ignore is a breaking change, so deprecate it first.
- Never tell failures apart by matching the text of an error. That text changes without notice.
- Keep secrets out of errors, logs, and debug output.
- Library code never prints to stdout.

### Library design

- Much of the hand-written logic exists more than once, for example once for each way to send the same request. A fix to one copy goes to the others in the same PR. Sharing the logic through an internal helper beats keeping copies in step.
- Match the other SDKs on behavior: helper and option names, defaults, wire values, retry rules, credential precedence, and environment variables. Take structure, naming style, and API shape from this language. Put a divergence in the PR description, not in a code comment.
- Something presented as immutable can't be changed by the caller. Don't hand out a reference that lets them.
- A helper that makes requests hangs off the resource it belongs to.

### Examples

- An example is a runnable program against a real backend. It uses only the public API, reads credentials and configuration from the environment, and has no debug output or workarounds.
- A new public helper usually comes with an example.

## TypeScript

### Overview

- Setup instructions live in [CONTRIBUTING.md](CONTRIBUTING.md).
- `src/lib/` and `examples/` are hand-written. The generator never touches them. The generator's own files have custom code mixed in, including `src/client.ts` and files under `src/core/`, `src/internal/`, and `src/resources/`.
- A wrong return type in `api.md` is a generator regression.
- The version lives in `package.json`, `src/version.ts`, and `.version-manifest.json`.

### Build, test, lint

- The package manager is pnpm.
- Run `./scripts/format` before you push as well. For a quick check, the tools to call directly are `prettier`, `eslint`, `tsc`, `vitest`, and `pnpm`.
- CI's `detect-breaking-changes` checks out the generated tests from the base and runs `./scripts/lint` to see whether they still type-check against your branch.
- Anything a user can import without reaching into `src/internal/` or `src/lib/internal/` is public, documented or not, because the package's `exports` map exposes every other module. So new things start unexported or in `src/internal/`, and are made public on purpose.
- A change that only `tsc` notices doesn't break a running program, but it can fail a user's build, so avoid it where you can and call it out in the PR where you can't.
- Deprecating a name or an option means marking it `@deprecated` in its doc comment. A deprecated option logs a deprecation message when it's passed.
- A package the SDK imports only for types can be a normal dependency. Use a platform API instead of a new runtime dependency.
- Security floors go under `pnpm.overrides`, scoped to a major version (`"pkg@N": "^N.x.y"`).

### Runtimes and bundling

The SDK runs on Node, Deno, Bun, edge runtimes, and in browsers. Bundlers follow every statically resolvable import, including a lazy `import('./relative/path')`, and a `node:` builtin in the resulting chunk fails a browser build.

- Code that references a Node builtin lives in a module named `node.ts` that the package.json `browser` field swaps for a shim. Everything else in `src/` is runtime-agnostic. eslint enforces this. `import type` of a builtin is fine anywhere, because types are erased.
- Node-only modules are best imported by the user and passed into the SDK. SDK-internal code doesn't import them, statically or dynamically.
- If an internal reference can't be avoided, go through `src/internal/node.ts` with a lazy import, and shim the module in the package.json `browser` field. The shim is a `<name>.browser.ts` with the same exports, which throw when they're used.
- Don't hide imports from bundlers with `webpackIgnore` comments, variable specifiers, or `eval`. Don't reference `process` at module scope unless a `typeof process` (or `globalThis.process?.`) guard covers it.
- Read environment variables with `readEnv`, not `process.env`. Outside Node-only modules, use `src/internal/utils/base64.ts` and `uuid4()`, not `Buffer` or `require`.
- Reach the file system through `src/internal/secure-fs/node.ts`, not through `fs`. eslint enforces this. The rule in `eslint.config.mjs` lists the files that still use `fs`, and a file comes off the list when it moves over.
- Start and signal processes through `src/internal/secure-process/node.ts`, not through `child_process` or `process.kill`. The rule for it has a list of its own.
- A `*Sync` call blocks the caller's event loop.

### Code organization

- Everything in `src/lib/` is public except `src/lib/internal/`, which the `exports` map blocks the same way it blocks `src/internal/`. SDK-only plumbing goes in `src/internal/`, and a type that's part of the public API goes in `src/core/`.
- Shared primitives, such as `sleep`, are in `src/internal/utils/`.
- Helper classes are re-exported from the resource that creates them. Like generated methods, a helper takes the resource ID as its first argument.

### Errors

- A failure that comes from SDK- or API-specific logic throws `AnthropicError` or a subclass, so callers can catch the SDK's failures in one place. An API failure is an `APIError` or a subclass.
- The class for a status is in `src/core/error.ts`. Where the spec declares error codes, the class for a code extends its status class, and sits in the resource file that has its details type.
- `APIError` has members for the properties every error body shares, `null` when the body lacks one. With error codes it also has `errorCode` and `details`, and the class for a code narrows those two.
- An error event in a stream throws a plain `APIError` with no status.
- When a check fails, use the standard `TypeError`, or `RangeError` for a value out of range, where any JavaScript library would, as `buildHeaders` does for a header name that isn't a string. That also covers options that can't be combined. Avoid a bare `Error`, because a caller can't tell it apart from anything else.
- Format caught values with `castToError`, or with `e instanceof Error ? e.message : String(e)`. Don't write `(e as Error).message`.
- Detect an abort with `isAbortError(err)` from `src/internal/errors.ts`, not with `instanceof`.
- Log through the client's logger (`loggerFor(client)`), not `console`.

### Common mistakes

- **Hand-listing generated fields where a missed member would cause a bug, with no tripwire.** A tripwire stops compiling when the spec changes the generated type without the hand-written list. `tsc` enforces them through `./scripts/lint`, not the test runner.
- **Validating what the API validates.** `null` is the only off-switch for a configurable cap.
- **Leaking through abort listeners.** A listener on the caller's signal lives as long as that signal does, and so does everything its closure captures.
  - Build the listener in a small separate function that takes only what it needs, as `_makeAbort` in `src/client.ts` does. An arrow function written inline captures the whole enclosing scope, the request body and options included, and a long-lived signal then keeps all of it from being collected.
  - Add listeners with `{ once: true }`, and also remove them when the work finishes, because `once` only removes a listener if the signal actually aborts.
- **Tagging `@internal` loosely.** The build drops any statement whose doc comment contains `@internal` from the published types, including an `import` under a file-header comment. Tag only a declaration that no published type refers to. `./scripts/lint` type-checks the built declarations, and the generated tests against them, so a tag that breaks either fails there.
- **Returning early on abort.** An async function calls `signal.throwIfAborted()`. Only an async generator returns quietly.

### Style notes

- Private members use `#name`, not the TypeScript `private` keyword.
- When the checker is the one that is wrong, use `@ts-expect-error` with a reason, not `@ts-ignore`, so the suppression fails when it's no longer needed.
- Return `unknown`, not `any`. Avoid `as never` and `as unknown as` casts unless absolutely necessary. Narrow unions with the discriminator, not a structural cast.
- Model a state that has several cases as one discriminated union, not as parallel maps.
- Derive types from a single constant (`(typeof X)[number]`), so the list and the type can't drift apart.
- Options that stay in JavaScript are camelCase. Anything sent to the API as-is keeps its snake_case wire name.
- Acronyms are capitalized (`APIError`).
- Say "promise", not "task".
- JSDoc has no `{type}` on `@param`, and it uses `@default` for defaults. Every public field gets a doc comment.
- Split a large module by concern.
- Examples keep clients inside `main()`.

### Tests

- Reuse SDK internals in tests, such as `_iterSSEMessages`. Don't write a second SSE parser.
- Use `test.each` for cases that differ only in input, and snapshots for large expected values.
- A new header merge rule needs a case in `tests/buildHeaders.test.ts` for each `HeadersLike` shape.

## Rules the Claude SDKs share

### Stable and beta

- Stable and beta are parallel copies: the generated types, and the hand-written helpers over them. When you change one, check whether its stable or beta twin needs the same change.
- The ways to create a message are copies too. Behavior added to `create` usually belongs on the streaming, parsing, and tool-runner entry points.

### Headers

- The headers that hold a list are `anthropic-beta` and `x-stainless-helper`, both comma-joined. Merge `x-stainless-helper` through the existing helper.
- A method for a beta API adds that API's `anthropic-beta` value by default, joined with the caller's betas. A helper that needs a beta adds it the same way. It doesn't ask the caller to add it.
- The `x-stainless-helper` values are shared with the other SDKs, and telemetry matches on them, so don't rename one.
- Matching the other SDKs also covers header semantics, model-visible strings, and helper shapes such as the accumulated stream returning the non-streaming `Message`. Where this SDK has them, it covers client-side policies such as the non-streaming `max_tokens`/timeout guard too.

### Errors

- An error body has `error.type`, `error.message`, and `error.details`, and `error.details.error_code` names the specific failure. Every error for an API response exposes all four, whichever class it is.
- An `error` event in a stream arrives after a 200 response, so it never gets the class for a status or a code. Tell those failures apart by the `error.type` in the event.

### Models

- Examples use a current model ID, or the generated constant for one. Bedrock examples use an inference-profile model ID (a `global.` prefix, or a regional one such as `us.`).

### Platform clients

- Protocol translation for a platform (`model` into the URL, `anthropic_version` and `anthropic_beta` into the body) is mapping, not rewriting the request.
- A platform client never sends a first-party credential (`ANTHROPIC_API_KEY`, `ANTHROPIC_AUTH_TOKEN`, a profile) to the platform's host.
- A resource a platform doesn't serve is left off the client's type, or fails with an error that says so.
- The platform clients each resolve credentials and translate requests, so they are copies as well.

### Streaming and tools

- The accumulators copy the `message_delta` fields by hand, and a missed field is dropped quietly, so that list needs a tripwire test. When codegen adds a field, handle it for stable and for beta, then update the tripwire.
- Apply a `message_delta` field only when it is present. An omitted key keeps the earlier value, and a present one replaces it, even an empty list. A `null` usage counter counts as omitted.
- Not every block has deltas. Some arrive complete in `content_block_start` (`redacted_thinking`, server-tool and MCP tool results), others as a placeholder plus one delta (compaction), and new block types keep appearing. So default to passing a whole block through.
- A failure inside a tool isn't an SDK failure. The tool runner sends it to the model as an `is_error` tool result.

## Rules the Claude SDKs and the CLI share

- An unreleased API feature has its own branch, and hand-written work for that feature targets it. Those branches get force-pushed, so rebase with `git rebase --onto <new-base> <old-base-sha>`.
