## Contributing to documentation

The documentation for this SDK lives at [platform.claude.com/docs/en/api/sdks/typescript](https://platform.claude.com/docs/en/api/sdks/typescript). To suggest changes, open an issue.

## Setting up the environment

This repository uses [`pnpm`](https://pnpm.io/).
Other package managers may work but are not officially supported for development.

To set up the repository, run:

```sh
$ pnpm install
$ pnpm build
```

This will install all the required dependencies and build output files to `dist/`.

## Modifying/Adding code

Most of the SDK is generated code. Modifications to code will be persisted between generations, but may
result in merge conflicts between manual patches and changes from the generator. The generator will never
modify the contents of the `src/lib/` and `examples/` directories.

## Adding and running examples

All files in the `examples/` directory are not modified by the generator and can be freely edited or added to.

```ts
// add an example to examples/<your-example>.ts

#!/usr/bin/env node
…
```

```sh
$ chmod +x examples/<your-example>.ts
# the example imports the package by name, which resolves to the built output, so build first
$ pnpm build
# run the example against your api (Node.js 22.18 or later runs TypeScript files directly)
$ node examples/<your-example>.ts
```

## Using the repository from source

If you’d like to use the repository from source, you can either install from git or link to a cloned repository:

To install via git:

```sh
$ npm install git+ssh://git@github.com:anthropics/anthropic-sdk-typescript.git
```

Alternatively, to link a local copy of the repo:

```sh
# Clone
$ git clone https://www.github.com/anthropics/anthropic-sdk-typescript
$ cd anthropic-sdk-typescript

# With yarn
$ yarn link
$ cd ../my-package
$ yarn link @anthropic-ai/sdk

# With pnpm
$ pnpm link --global
$ cd ../my-package
$ pnpm link --global @anthropic-ai/sdk
```

## Running tests

Most tests require you to [set up a mock server](https://github.com/dgellow/steady) against the OpenAPI spec to run the tests.

```sh
$ ./scripts/mock
```

```sh
$ pnpm run test
```

## Linting and formatting

This repository uses [prettier](https://www.npmjs.com/package/prettier) and
[eslint](https://www.npmjs.com/package/eslint) to format the code in the repository.

To lint:

```sh
$ pnpm lint
```

To format and fix all lint issues automatically:

```sh
$ pnpm fix
```

## Publishing and releases

Changes made to this repository via the automated release PR pipeline should publish to npm automatically. If
the changes aren't made through the automated pipeline, you may want to make releases manually.

### Publish with a GitHub workflow

You can release to package managers by manually running [the `Create releases` GitHub action](https://www.github.com/anthropics/anthropic-sdk-typescript/actions/workflows/create-releases.yml) with the path of the package to publish, e.g. `.` or `packages/vertex-sdk`. This requires a setup organization or repository secret to be set up.

Don't publish from your own machine. `bin/publish-npm` is only for that workflow, even with an `NPM_TOKEN` set in
the environment.

## License

By contributing to this repository, you agree that your contributions are licensed under the Apache License, Version 2.0 (see [LICENSE](LICENSE)).
