# Migration guide

To upgrade to version 1 of the SDK, follow the [migration guide](https://platform.claude.com/docs/en/api/migration-2026-10-21#typescript) in the Claude API docs.
