# <img src=".github/logo.svg" alt="" width="32"> Anthropic SDK for TypeScript

[![NPM version](https://img.shields.io/npm/v/@anthropic-ai/sdk.svg)](https://npmjs.org/package/@anthropic-ai/sdk)

The Anthropic SDK for TypeScript provides access to the [Claude API](https://docs.anthropic.com/en/api/) from server-side TypeScript or JavaScript applications.

## Documentation

Full documentation is available at **[platform.claude.com/docs/en/api/sdks/typescript](https://platform.claude.com/docs/en/api/sdks/typescript)**.

## Installation

```sh
npm install @anthropic-ai/sdk
```

## Getting started

```js
import Anthropic from '@anthropic-ai/sdk';

const client = new Anthropic({
  apiKey: process.env['ANTHROPIC_API_KEY'], // This is the default and can be omitted
});

const message = await client.messages.create({
  max_tokens: 1024,
  messages: [{ role: 'user', content: 'Hello, Claude' }],
  model: 'claude-opus-5-6',
});

console.log(message.content);
```

## Requirements

TypeScript >= 5.0 is supported.

The following runtimes are supported:

- Node.js 20 LTS or later ([non-EOL](https://endoflife.date/nodejs)) versions.
- Deno v1.28.0 or higher.
- Bun 1.0 or later.
- Cloudflare Workers.
- Vercel Edge Runtime.
- Jest 28 or greater with the `"node"` environment (`"jsdom"` is not supported at this time).
- Nitro v2.6 or greater.
- Web browsers: disabled by default to avoid exposing your secret API credentials (see [API key best practices](https://support.anthropic.com/en/articles/9767949-api-key-best-practices-keeping-your-keys-safe-and-secure)). Enable browser support by explicitly setting `dangerouslyAllowBrowser` to `true`.

Note that React Native is not supported at this time.

If you are interested in other runtime environments, please open or upvote an issue.

## Contributing

See [CONTRIBUTING.md](./CONTRIBUTING.md).

## License

This project is licensed under the Apache License, Version 2.0. See the [LICENSE](LICENSE) file for details. Versions released before the change from the MIT License, and third-party contributions merged before it, remain under the MIT License. See [LICENSE-MIT](LICENSE-MIT).
