# Anthropic

# Shared

Types:

- <code><a href="./src/resources/shared.ts">APIErrorObject</a></code>
- <code><a href="./src/resources/shared.ts">AuthenticationErrorObject</a></code>
- <code><a href="./src/resources/shared.ts">BillingErrorObject</a></code>
- <code><a href="./src/resources/shared.ts">ClaudeCodeKeyCreatorNotMemberErrorDetails</a></code>
- <code><a href="./src/resources/shared.ts">ClaudeCodeVersionTooOldErrorDetails</a></code>
- <code><a href="./src/resources/shared.ts">CMEKContextUnavailableErrorDetails</a></code>
- <code><a href="./src/resources/shared.ts">CMEKKeyDisabledErrorDetails</a></code>
- <code><a href="./src/resources/shared.ts">CMEKKeyNetworkBlockedErrorDetails</a></code>
- <code><a href="./src/resources/shared.ts">CMEKKeyUnreachableErrorDetails</a></code>
- <code><a href="./src/resources/shared.ts">CMEKNotApprovedErrorDetails</a></code>
- <code><a href="./src/resources/shared.ts">ContractSpendLimitReachedErrorDetails</a></code>
- <code><a href="./src/resources/shared.ts">EnforcedSpendLimitReachedErrorDetails</a></code>
- <code><a href="./src/resources/shared.ts">ErrorDetails</a></code>
- <code><a href="./src/resources/shared.ts">ErrorObject</a></code>
- <code><a href="./src/resources/shared.ts">ErrorResponse</a></code>
- <code><a href="./src/resources/shared.ts">ErrorType</a></code>
- <code><a href="./src/resources/shared.ts">GatewayTimeoutErrorObject</a></code>
- <code><a href="./src/resources/shared.ts">InferenceGeoRequiredErrorDetails</a></code>
- <code><a href="./src/resources/shared.ts">InvalidRequestErrorObject</a></code>
- <code><a href="./src/resources/shared.ts">LinkedBillingRequiredErrorDetails</a></code>
- <code><a href="./src/resources/shared.ts">LinkedOrganizationBillingUnavailableErrorDetails</a></code>
- <code><a href="./src/resources/shared.ts">LinkedOrganizationSpendLimitReachedErrorDetails</a></code>
- <code><a href="./src/resources/shared.ts">NotFoundErrorObject</a></code>
- <code><a href="./src/resources/shared.ts">OrganizationMediaURLsDisabledErrorDetails</a></code>
- <code><a href="./src/resources/shared.ts">OrganizationOnHoldErrorDetails</a></code>
- <code><a href="./src/resources/shared.ts">OrganizationTypeNotSupportedErrorDetails</a></code>
- <code><a href="./src/resources/shared.ts">OrganizationURLFetchDisabledErrorDetails</a></code>
- <code><a href="./src/resources/shared.ts">OverloadedErrorObject</a></code>
- <code><a href="./src/resources/shared.ts">ParentOrganizationRequiredErrorDetails</a></code>
- <code><a href="./src/resources/shared.ts">PermissionErrorObject</a></code>
- <code><a href="./src/resources/shared.ts">RampLimitExceededErrorDetails</a></code>
- <code><a href="./src/resources/shared.ts">RateLimitErrorObject</a></code>
- <code><a href="./src/resources/shared.ts">RequestBodyEncodingInvalidErrorDetails</a></code>
- <code><a href="./src/resources/shared.ts">RequestBodyEncodingUnsupportedErrorDetails</a></code>
- <code><a href="./src/resources/shared.ts">RequestBodyTooLargeAfterDecodingErrorDetails</a></code>
- <code><a href="./src/resources/shared.ts">RequestJSONValuesLimitExceededErrorDetails</a></code>
- <code><a href="./src/resources/shared.ts">SandboxEgressRestrictedErrorDetails</a></code>
- <code><a href="./src/resources/shared.ts">SkillNameTakenErrorDetails</a></code>
- <code><a href="./src/resources/shared.ts">StorageNotReadyErrorDetails</a></code>
- <code><a href="./src/resources/shared.ts">UnsupportedCharsetErrorDetails</a></code>
- <code><a href="./src/resources/shared.ts">WorkspaceHumanReviewDisabledErrorDetails</a></code>
- <code><a href="./src/resources/shared.ts">AuthenticationError</a></code>
- <code><a href="./src/resources/shared.ts">InvalidRequestError</a></code>
- <code><a href="./src/resources/shared.ts">BillingError</a></code>
- <code><a href="./src/resources/shared.ts">GatewayTimeoutError</a></code>
- <code><a href="./src/resources/shared.ts">NotFoundError</a></code>
- <code><a href="./src/resources/shared.ts">OverloadedError</a></code>
- <code><a href="./src/resources/shared.ts">PermissionError</a></code>
- <code><a href="./src/resources/shared.ts">RateLimitError</a></code>
- <code><a href="./src/resources/shared.ts">ClaudeCodeKeyCreatorNotMemberError</a></code>
- <code><a href="./src/resources/shared.ts">ClaudeCodeVersionTooOldError</a></code>
- <code><a href="./src/resources/shared.ts">CMEKKeyDisabledError</a></code>
- <code><a href="./src/resources/shared.ts">CMEKKeyNetworkBlockedError</a></code>
- <code><a href="./src/resources/shared.ts">CMEKNotApprovedError</a></code>
- <code><a href="./src/resources/shared.ts">InferenceGeoRequiredError</a></code>
- <code><a href="./src/resources/shared.ts">OrganizationOnHoldError</a></code>
- <code><a href="./src/resources/shared.ts">OrganizationTypeNotSupportedError</a></code>
- <code><a href="./src/resources/shared.ts">OrganizationURLFetchDisabledError</a></code>
- <code><a href="./src/resources/shared.ts">ParentOrganizationRequiredError</a></code>
- <code><a href="./src/resources/shared.ts">RequestBodyEncodingInvalidError</a></code>
- <code><a href="./src/resources/shared.ts">RequestBodyEncodingUnsupportedError</a></code>
- <code><a href="./src/resources/shared.ts">RequestJSONValuesLimitExceededError</a></code>
- <code><a href="./src/resources/shared.ts">UnsupportedCharsetError</a></code>
- <code><a href="./src/resources/shared.ts">WorkspaceHumanReviewDisabledError</a></code>
- <code><a href="./src/resources/shared.ts">LinkedOrganizationBillingUnavailableError</a></code>
- <code><a href="./src/resources/shared.ts">LinkedOrganizationSpendLimitReachedError</a></code>
- <code><a href="./src/resources/shared.ts">LinkedBillingRequiredError</a></code>
- <code><a href="./src/resources/shared.ts">OrganizationMediaURLsDisabledError</a></code>
- <code><a href="./src/resources/shared.ts">SandboxEgressRestrictedError</a></code>
- <code><a href="./src/resources/shared.ts">SkillNameTakenError</a></code>
- <code><a href="./src/resources/shared.ts">RequestBodyTooLargeAfterDecodingError</a></code>
- <code><a href="./src/resources/shared.ts">ContractSpendLimitReachedError</a></code>
- <code><a href="./src/resources/shared.ts">EnforcedSpendLimitReachedError</a></code>
- <code><a href="./src/resources/shared.ts">RampLimitExceededError</a></code>
- <code><a href="./src/resources/shared.ts">CMEKContextUnavailableError</a></code>
- <code><a href="./src/resources/shared.ts">CMEKKeyUnreachableError</a></code>
- <code><a href="./src/resources/shared.ts">StorageNotReadyError</a></code>

# Messages

Types:

- <code><a href="./src/resources/messages/messages.ts">AssistantMessageParam</a></code>
- <code><a href="./src/resources/messages/messages.ts">AvailableToolsLimitExceededErrorDetails</a></code>
- <code><a href="./src/resources/messages/messages.ts">Base64ImageSource</a></code>
- <code><a href="./src/resources/messages/messages.ts">Base64PDFSource</a></code>
- <code><a href="./src/resources/messages/messages.ts">BashCodeExecutionOutputBlock</a></code>
- <code><a href="./src/resources/messages/messages.ts">BashCodeExecutionOutputBlockParam</a></code>
- <code><a href="./src/resources/messages/messages.ts">BashCodeExecutionResultBlock</a></code>
- <code><a href="./src/resources/messages/messages.ts">BashCodeExecutionResultBlockParam</a></code>
- <code><a href="./src/resources/messages/messages.ts">BashCodeExecutionToolResultBlock</a></code>
- <code><a href="./src/resources/messages/messages.ts">BashCodeExecutionToolResultBlockParam</a></code>
- <code><a href="./src/resources/messages/messages.ts">BashCodeExecutionToolResultErrorCode</a></code>
- <code><a href="./src/resources/messages/messages.ts">BashCodeExecutionToolResultErrorObject</a></code>
- <code><a href="./src/resources/messages/messages.ts">BashCodeExecutionToolResultErrorParam</a></code>
- <code><a href="./src/resources/messages/messages.ts">BrowserClickTarget</a></code>
- <code><a href="./src/resources/messages/messages.ts">BrowserCloseTabConfig</a></code>
- <code><a href="./src/resources/messages/messages.ts">BrowserCloseTabInput</a></code>
- <code><a href="./src/resources/messages/messages.ts">BrowserCloseTabToolUseBlock</a></code>
- <code><a href="./src/resources/messages/messages.ts">BrowserCoordinateTarget</a></code>
- <code><a href="./src/resources/messages/messages.ts">BrowserDoubleClickConfig</a></code>
- <code><a href="./src/resources/messages/messages.ts">BrowserDoubleClickInput</a></code>
- <code><a href="./src/resources/messages/messages.ts">BrowserDoubleClickToolUseBlock</a></code>
- <code><a href="./src/resources/messages/messages.ts">BrowserFileUploadConfig</a></code>
- <code><a href="./src/resources/messages/messages.ts">BrowserFileUploadInput</a></code>
- <code><a href="./src/resources/messages/messages.ts">BrowserFileUploadToolUseBlock</a></code>
- <code><a href="./src/resources/messages/messages.ts">BrowserFindConfig</a></code>
- <code><a href="./src/resources/messages/messages.ts">BrowserFindInput</a></code>
- <code><a href="./src/resources/messages/messages.ts">BrowserFindToolUseBlock</a></code>
- <code><a href="./src/resources/messages/messages.ts">BrowserFormInputConfig</a></code>
- <code><a href="./src/resources/messages/messages.ts">BrowserFormInputInput</a></code>
- <code><a href="./src/resources/messages/messages.ts">BrowserFormInputToolUseBlock</a></code>
- <code><a href="./src/resources/messages/messages.ts">BrowserFormInputValue</a></code>
- <code><a href="./src/resources/messages/messages.ts">BrowserGetPageTextConfig</a></code>
- <code><a href="./src/resources/messages/messages.ts">BrowserGetPageTextInput</a></code>
- <code><a href="./src/resources/messages/messages.ts">BrowserGetPageTextToolUseBlock</a></code>
- <code><a href="./src/resources/messages/messages.ts">BrowserHoldKeyConfig</a></code>
- <code><a href="./src/resources/messages/messages.ts">BrowserHoldKeyInput</a></code>
- <code><a href="./src/resources/messages/messages.ts">BrowserHoldKeyToolUseBlock</a></code>
- <code><a href="./src/resources/messages/messages.ts">BrowserHoverConfig</a></code>
- <code><a href="./src/resources/messages/messages.ts">BrowserHoverInput</a></code>
- <code><a href="./src/resources/messages/messages.ts">BrowserHoverToolUseBlock</a></code>
- <code><a href="./src/resources/messages/messages.ts">BrowserJavascriptExecConfig</a></code>
- <code><a href="./src/resources/messages/messages.ts">BrowserJavascriptExecInput</a></code>
- <code><a href="./src/resources/messages/messages.ts">BrowserJavascriptExecToolUseBlock</a></code>
- <code><a href="./src/resources/messages/messages.ts">BrowserKeyConfig</a></code>
- <code><a href="./src/resources/messages/messages.ts">BrowserKeyInput</a></code>
- <code><a href="./src/resources/messages/messages.ts">BrowserKeyToolUseBlock</a></code>
- <code><a href="./src/resources/messages/messages.ts">BrowserLeftClickConfig</a></code>
- <code><a href="./src/resources/messages/messages.ts">BrowserLeftClickDragConfig</a></code>
- <code><a href="./src/resources/messages/messages.ts">BrowserLeftClickDragInput</a></code>
- <code><a href="./src/resources/messages/messages.ts">BrowserLeftClickDragToolUseBlock</a></code>
- <code><a href="./src/resources/messages/messages.ts">BrowserLeftClickInput</a></code>
- <code><a href="./src/resources/messages/messages.ts">BrowserLeftClickToolUseBlock</a></code>
- <code><a href="./src/resources/messages/messages.ts">BrowserLeftMouseDownConfig</a></code>
- <code><a href="./src/resources/messages/messages.ts">BrowserLeftMouseDownInput</a></code>
- <code><a href="./src/resources/messages/messages.ts">BrowserLeftMouseDownToolUseBlock</a></code>
- <code><a href="./src/resources/messages/messages.ts">BrowserLeftMouseUpConfig</a></code>
- <code><a href="./src/resources/messages/messages.ts">BrowserLeftMouseUpInput</a></code>
- <code><a href="./src/resources/messages/messages.ts">BrowserLeftMouseUpToolUseBlock</a></code>
- <code><a href="./src/resources/messages/messages.ts">BrowserListTabsConfig</a></code>
- <code><a href="./src/resources/messages/messages.ts">BrowserListTabsInput</a></code>
- <code><a href="./src/resources/messages/messages.ts">BrowserListTabsToolUseBlock</a></code>
- <code><a href="./src/resources/messages/messages.ts">BrowserMemberInput</a></code>
- <code><a href="./src/resources/messages/messages.ts">BrowserMemberName</a></code>
- <code><a href="./src/resources/messages/messages.ts">BrowserMiddleClickConfig</a></code>
- <code><a href="./src/resources/messages/messages.ts">BrowserMiddleClickInput</a></code>
- <code><a href="./src/resources/messages/messages.ts">BrowserMiddleClickToolUseBlock</a></code>
- <code><a href="./src/resources/messages/messages.ts">BrowserMouseMoveConfig</a></code>
- <code><a href="./src/resources/messages/messages.ts">BrowserMouseMoveInput</a></code>
- <code><a href="./src/resources/messages/messages.ts">BrowserMouseMoveToolUseBlock</a></code>
- <code><a href="./src/resources/messages/messages.ts">BrowserNavigateConfig</a></code>
- <code><a href="./src/resources/messages/messages.ts">BrowserNavigateInput</a></code>
- <code><a href="./src/resources/messages/messages.ts">BrowserNavigateToolUseBlock</a></code>
- <code><a href="./src/resources/messages/messages.ts">BrowserNewTabConfig</a></code>
- <code><a href="./src/resources/messages/messages.ts">BrowserNewTabInput</a></code>
- <code><a href="./src/resources/messages/messages.ts">BrowserNewTabToolUseBlock</a></code>
- <code><a href="./src/resources/messages/messages.ts">BrowserReadConsoleConfig</a></code>
- <code><a href="./src/resources/messages/messages.ts">BrowserReadConsoleInput</a></code>
- <code><a href="./src/resources/messages/messages.ts">BrowserReadConsoleToolUseBlock</a></code>
- <code><a href="./src/resources/messages/messages.ts">BrowserReadNetworkConfig</a></code>
- <code><a href="./src/resources/messages/messages.ts">BrowserReadNetworkInput</a></code>
- <code><a href="./src/resources/messages/messages.ts">BrowserReadNetworkToolUseBlock</a></code>
- <code><a href="./src/resources/messages/messages.ts">BrowserReadPageConfig</a></code>
- <code><a href="./src/resources/messages/messages.ts">BrowserReadPageFilter</a></code>
- <code><a href="./src/resources/messages/messages.ts">BrowserReadPageInput</a></code>
- <code><a href="./src/resources/messages/messages.ts">BrowserReadPageToolUseBlock</a></code>
- <code><a href="./src/resources/messages/messages.ts">BrowserRefTarget</a></code>
- <code><a href="./src/resources/messages/messages.ts">BrowserRightClickConfig</a></code>
- <code><a href="./src/resources/messages/messages.ts">BrowserRightClickInput</a></code>
- <code><a href="./src/resources/messages/messages.ts">BrowserRightClickToolUseBlock</a></code>
- <code><a href="./src/resources/messages/messages.ts">BrowserScreenshotConfig</a></code>
- <code><a href="./src/resources/messages/messages.ts">BrowserScreenshotInput</a></code>
- <code><a href="./src/resources/messages/messages.ts">BrowserScreenshotToolUseBlock</a></code>
- <code><a href="./src/resources/messages/messages.ts">BrowserScrollConfig</a></code>
- <code><a href="./src/resources/messages/messages.ts">BrowserScrollDirection</a></code>
- <code><a href="./src/resources/messages/messages.ts">BrowserScrollInput</a></code>
- <code><a href="./src/resources/messages/messages.ts">BrowserScrollToConfig</a></code>
- <code><a href="./src/resources/messages/messages.ts">BrowserScrollToInput</a></code>
- <code><a href="./src/resources/messages/messages.ts">BrowserScrollToToolUseBlock</a></code>
- <code><a href="./src/resources/messages/messages.ts">BrowserScrollToolUseBlock</a></code>
- <code><a href="./src/resources/messages/messages.ts">BrowserStateBlockParam</a></code>
- <code><a href="./src/resources/messages/messages.ts">BrowserStateChange</a></code>
- <code><a href="./src/resources/messages/messages.ts">BrowserStateChangeDownloadCompleted</a></code>
- <code><a href="./src/resources/messages/messages.ts">BrowserStateChangeDownloadFailed</a></code>
- <code><a href="./src/resources/messages/messages.ts">BrowserStateChangeDownloadStarted</a></code>
- <code><a href="./src/resources/messages/messages.ts">BrowserStateChangeTabOpened</a></code>
- <code><a href="./src/resources/messages/messages.ts">BrowserStateTabEntry</a></code>
- <code><a href="./src/resources/messages/messages.ts">BrowserSwitchTabConfig</a></code>
- <code><a href="./src/resources/messages/messages.ts">BrowserSwitchTabInput</a></code>
- <code><a href="./src/resources/messages/messages.ts">BrowserSwitchTabToolUseBlock</a></code>
- <code><a href="./src/resources/messages/messages.ts">BrowserToolUseBlock</a></code>
- <code><a href="./src/resources/messages/messages.ts">BrowserToolset20260801</a></code>
- <code><a href="./src/resources/messages/messages.ts">BrowserToolsetConfigs</a></code>
- <code><a href="./src/resources/messages/messages.ts">BrowserTripleClickConfig</a></code>
- <code><a href="./src/resources/messages/messages.ts">BrowserTripleClickInput</a></code>
- <code><a href="./src/resources/messages/messages.ts">BrowserTripleClickToolUseBlock</a></code>
- <code><a href="./src/resources/messages/messages.ts">BrowserTypeConfig</a></code>
- <code><a href="./src/resources/messages/messages.ts">BrowserTypeInput</a></code>
- <code><a href="./src/resources/messages/messages.ts">BrowserTypeToolUseBlock</a></code>
- <code><a href="./src/resources/messages/messages.ts">BrowserWaitConfig</a></code>
- <code><a href="./src/resources/messages/messages.ts">BrowserWaitInput</a></code>
- <code><a href="./src/resources/messages/messages.ts">BrowserWaitToolUseBlock</a></code>
- <code><a href="./src/resources/messages/messages.ts">BrowserZoomConfig</a></code>
- <code><a href="./src/resources/messages/messages.ts">BrowserZoomInput</a></code>
- <code><a href="./src/resources/messages/messages.ts">BrowserZoomToolUseBlock</a></code>
- <code><a href="./src/resources/messages/messages.ts">CacheControlEphemeral</a></code>
- <code><a href="./src/resources/messages/messages.ts">CacheCreation</a></code>
- <code><a href="./src/resources/messages/messages.ts">CacheMissMessagesChanged</a></code>
- <code><a href="./src/resources/messages/messages.ts">CacheMissModelChanged</a></code>
- <code><a href="./src/resources/messages/messages.ts">CacheMissPreviousMessageNotFound</a></code>
- <code><a href="./src/resources/messages/messages.ts">CacheMissReason</a></code>
- <code><a href="./src/resources/messages/messages.ts">CacheMissSystemChanged</a></code>
- <code><a href="./src/resources/messages/messages.ts">CacheMissToolsChanged</a></code>
- <code><a href="./src/resources/messages/messages.ts">CacheMissUnavailable</a></code>
- <code><a href="./src/resources/messages/messages.ts">CitationCharLocation</a></code>
- <code><a href="./src/resources/messages/messages.ts">CitationCharLocationParam</a></code>
- <code><a href="./src/resources/messages/messages.ts">CitationContentBlockLocation</a></code>
- <code><a href="./src/resources/messages/messages.ts">CitationContentBlockLocationParam</a></code>
- <code><a href="./src/resources/messages/messages.ts">CitationPageLocation</a></code>
- <code><a href="./src/resources/messages/messages.ts">CitationPageLocationParam</a></code>
- <code><a href="./src/resources/messages/messages.ts">CitationSearchResultLocationParam</a></code>
- <code><a href="./src/resources/messages/messages.ts">CitationWebSearchResultLocationParam</a></code>
- <code><a href="./src/resources/messages/messages.ts">CitationsConfig</a></code>
- <code><a href="./src/resources/messages/messages.ts">CitationsConfigParam</a></code>
- <code><a href="./src/resources/messages/messages.ts">CitationsDelta</a></code>
- <code><a href="./src/resources/messages/messages.ts">CitationsSearchResultLocation</a></code>
- <code><a href="./src/resources/messages/messages.ts">CitationsWebSearchResultLocation</a></code>
- <code><a href="./src/resources/messages/messages.ts">ClientToolUnion</a></code>
- <code><a href="./src/resources/messages/messages.ts">CodeExecutionOutputBlock</a></code>
- <code><a href="./src/resources/messages/messages.ts">CodeExecutionOutputBlockParam</a></code>
- <code><a href="./src/resources/messages/messages.ts">CodeExecutionResultBlock</a></code>
- <code><a href="./src/resources/messages/messages.ts">CodeExecutionResultBlockParam</a></code>
- <code><a href="./src/resources/messages/messages.ts">CodeExecutionTool20250522</a></code>
- <code><a href="./src/resources/messages/messages.ts">CodeExecutionTool20250825</a></code>
- <code><a href="./src/resources/messages/messages.ts">CodeExecutionTool20260120</a></code>
- <code><a href="./src/resources/messages/messages.ts">CodeExecutionTool20260521</a></code>
- <code><a href="./src/resources/messages/messages.ts">CodeExecutionToolResultBlock</a></code>
- <code><a href="./src/resources/messages/messages.ts">CodeExecutionToolResultBlockContent</a></code>
- <code><a href="./src/resources/messages/messages.ts">CodeExecutionToolResultBlockParam</a></code>
- <code><a href="./src/resources/messages/messages.ts">CodeExecutionToolResultBlockParamContent</a></code>
- <code><a href="./src/resources/messages/messages.ts">CodeExecutionToolResultErrorCode</a></code>
- <code><a href="./src/resources/messages/messages.ts">CodeExecutionToolResultErrorObject</a></code>
- <code><a href="./src/resources/messages/messages.ts">CodeExecutionToolResultErrorParam</a></code>
- <code><a href="./src/resources/messages/messages.ts">CompactionBlockAmbiguousErrorDetails</a></code>
- <code><a href="./src/resources/messages/messages.ts">CompactionBlockMisplacedErrorDetails</a></code>
- <code><a href="./src/resources/messages/messages.ts">CompactionContentMismatchErrorDetails</a></code>
- <code><a href="./src/resources/messages/messages.ts">CompactionIncompleteTurnErrorDetails</a></code>
- <code><a href="./src/resources/messages/messages.ts">CompactionNothingToSummarizeErrorDetails</a></code>
- <code><a href="./src/resources/messages/messages.ts">CompactionSignatureInvalidErrorDetails</a></code>
- <code><a href="./src/resources/messages/messages.ts">CompactionTooManyToolReferencesErrorDetails</a></code>
- <code><a href="./src/resources/messages/messages.ts">CompactionToolChangesMismatchErrorDetails</a></code>
- <code><a href="./src/resources/messages/messages.ts">CompactionUnavailableErrorDetails</a></code>
- <code><a href="./src/resources/messages/messages.ts">ComputerCursorPositionConfig</a></code>
- <code><a href="./src/resources/messages/messages.ts">ComputerCursorPositionInput</a></code>
- <code><a href="./src/resources/messages/messages.ts">ComputerCursorPositionToolUseBlock</a></code>
- <code><a href="./src/resources/messages/messages.ts">ComputerDoubleClickConfig</a></code>
- <code><a href="./src/resources/messages/messages.ts">ComputerDoubleClickInput</a></code>
- <code><a href="./src/resources/messages/messages.ts">ComputerDoubleClickToolUseBlock</a></code>
- <code><a href="./src/resources/messages/messages.ts">ComputerHoldKeyConfig</a></code>
- <code><a href="./src/resources/messages/messages.ts">ComputerHoldKeyInput</a></code>
- <code><a href="./src/resources/messages/messages.ts">ComputerHoldKeyToolUseBlock</a></code>
- <code><a href="./src/resources/messages/messages.ts">ComputerKeyConfig</a></code>
- <code><a href="./src/resources/messages/messages.ts">ComputerKeyInput</a></code>
- <code><a href="./src/resources/messages/messages.ts">ComputerKeyToolUseBlock</a></code>
- <code><a href="./src/resources/messages/messages.ts">ComputerLeftClickConfig</a></code>
- <code><a href="./src/resources/messages/messages.ts">ComputerLeftClickDragConfig</a></code>
- <code><a href="./src/resources/messages/messages.ts">ComputerLeftClickDragInput</a></code>
- <code><a href="./src/resources/messages/messages.ts">ComputerLeftClickDragToolUseBlock</a></code>
- <code><a href="./src/resources/messages/messages.ts">ComputerLeftClickInput</a></code>
- <code><a href="./src/resources/messages/messages.ts">ComputerLeftClickToolUseBlock</a></code>
- <code><a href="./src/resources/messages/messages.ts">ComputerLeftMouseDownConfig</a></code>
- <code><a href="./src/resources/messages/messages.ts">ComputerLeftMouseDownInput</a></code>
- <code><a href="./src/resources/messages/messages.ts">ComputerLeftMouseDownToolUseBlock</a></code>
- <code><a href="./src/resources/messages/messages.ts">ComputerLeftMouseUpConfig</a></code>
- <code><a href="./src/resources/messages/messages.ts">ComputerLeftMouseUpInput</a></code>
- <code><a href="./src/resources/messages/messages.ts">ComputerLeftMouseUpToolUseBlock</a></code>
- <code><a href="./src/resources/messages/messages.ts">ComputerMemberInput</a></code>
- <code><a href="./src/resources/messages/messages.ts">ComputerMemberName</a></code>
- <code><a href="./src/resources/messages/messages.ts">ComputerMiddleClickConfig</a></code>
- <code><a href="./src/resources/messages/messages.ts">ComputerMiddleClickInput</a></code>
- <code><a href="./src/resources/messages/messages.ts">ComputerMiddleClickToolUseBlock</a></code>
- <code><a href="./src/resources/messages/messages.ts">ComputerMouseMoveConfig</a></code>
- <code><a href="./src/resources/messages/messages.ts">ComputerMouseMoveInput</a></code>
- <code><a href="./src/resources/messages/messages.ts">ComputerMouseMoveToolUseBlock</a></code>
- <code><a href="./src/resources/messages/messages.ts">ComputerRightClickConfig</a></code>
- <code><a href="./src/resources/messages/messages.ts">ComputerRightClickInput</a></code>
- <code><a href="./src/resources/messages/messages.ts">ComputerRightClickToolUseBlock</a></code>
- <code><a href="./src/resources/messages/messages.ts">ComputerScreenshotConfig</a></code>
- <code><a href="./src/resources/messages/messages.ts">ComputerScreenshotInput</a></code>
- <code><a href="./src/resources/messages/messages.ts">ComputerScreenshotToolUseBlock</a></code>
- <code><a href="./src/resources/messages/messages.ts">ComputerScrollConfig</a></code>
- <code><a href="./src/resources/messages/messages.ts">ComputerScrollDirection</a></code>
- <code><a href="./src/resources/messages/messages.ts">ComputerScrollInput</a></code>
- <code><a href="./src/resources/messages/messages.ts">ComputerScrollToolUseBlock</a></code>
- <code><a href="./src/resources/messages/messages.ts">ComputerToolUseBlock</a></code>
- <code><a href="./src/resources/messages/messages.ts">ComputerToolset20260801</a></code>
- <code><a href="./src/resources/messages/messages.ts">ComputerToolsetConfigs</a></code>
- <code><a href="./src/resources/messages/messages.ts">ComputerTripleClickConfig</a></code>
- <code><a href="./src/resources/messages/messages.ts">ComputerTripleClickInput</a></code>
- <code><a href="./src/resources/messages/messages.ts">ComputerTripleClickToolUseBlock</a></code>
- <code><a href="./src/resources/messages/messages.ts">ComputerTypeConfig</a></code>
- <code><a href="./src/resources/messages/messages.ts">ComputerTypeInput</a></code>
- <code><a href="./src/resources/messages/messages.ts">ComputerTypeToolUseBlock</a></code>
- <code><a href="./src/resources/messages/messages.ts">ComputerWaitConfig</a></code>
- <code><a href="./src/resources/messages/messages.ts">ComputerWaitInput</a></code>
- <code><a href="./src/resources/messages/messages.ts">ComputerWaitToolUseBlock</a></code>
- <code><a href="./src/resources/messages/messages.ts">ComputerZoomConfig</a></code>
- <code><a href="./src/resources/messages/messages.ts">ComputerZoomInput</a></code>
- <code><a href="./src/resources/messages/messages.ts">ComputerZoomToolUseBlock</a></code>
- <code><a href="./src/resources/messages/messages.ts">Container</a></code>
- <code><a href="./src/resources/messages/messages.ts">ContainerParams</a></code>
- <code><a href="./src/resources/messages/messages.ts">ContainerSkill</a></code>
- <code><a href="./src/resources/messages/messages.ts">ContainerUploadBlock</a></code>
- <code><a href="./src/resources/messages/messages.ts">ContainerUploadBlockParam</a></code>
- <code><a href="./src/resources/messages/messages.ts">ContentBlock</a></code>
- <code><a href="./src/resources/messages/messages.ts">ContentBlockParam</a></code>
- <code><a href="./src/resources/messages/messages.ts">ContentBlockSource</a></code>
- <code><a href="./src/resources/messages/messages.ts">ContentBlockSourceContent</a></code>
- <code><a href="./src/resources/messages/messages.ts">ContentBlockStartEvent</a></code>
- <code><a href="./src/resources/messages/messages.ts">ContentBlockStopEvent</a></code>
- <code><a href="./src/resources/messages/messages.ts">Diagnostics</a></code>
- <code><a href="./src/resources/messages/messages.ts">DiagnosticsParam</a></code>
- <code><a href="./src/resources/messages/messages.ts">DirectCaller</a></code>
- <code><a href="./src/resources/messages/messages.ts">DocumentBlock</a></code>
- <code><a href="./src/resources/messages/messages.ts">DocumentBlockParam</a></code>
- <code><a href="./src/resources/messages/messages.ts">DocumentTextLimitExceededErrorDetails</a></code>
- <code><a href="./src/resources/messages/messages.ts">EncryptedCodeExecutionResultBlock</a></code>
- <code><a href="./src/resources/messages/messages.ts">EncryptedCodeExecutionResultBlockParam</a></code>
- <code><a href="./src/resources/messages/messages.ts">FileDocumentSource</a></code>
- <code><a href="./src/resources/messages/messages.ts">FileImageSource</a></code>
- <code><a href="./src/resources/messages/messages.ts">ImageBlockParam</a></code>
- <code><a href="./src/resources/messages/messages.ts">ImageDimensionsTooLargeErrorDetails</a></code>
- <code><a href="./src/resources/messages/messages.ts">ImageTransformationsParam</a></code>
- <code><a href="./src/resources/messages/messages.ts">InputJSONDelta</a></code>
- <code><a href="./src/resources/messages/messages.ts">JSONOutputFormat</a></code>
- <code><a href="./src/resources/messages/messages.ts">MediaDownloadFailedErrorDetails</a></code>
- <code><a href="./src/resources/messages/messages.ts">MediaProcessingFailedErrorDetails</a></code>
- <code><a href="./src/resources/messages/messages.ts">MemoryTool20250818</a></code>
- <code><a href="./src/resources/messages/messages.ts">Message</a></code>
- <code><a href="./src/resources/messages/messages.ts">MessageContentParam</a></code>
- <code><a href="./src/resources/messages/messages.ts">MessageCountTokensTool</a></code>
- <code><a href="./src/resources/messages/messages.ts">MessageCreateParamsContainer</a></code>
- <code><a href="./src/resources/messages/messages.ts">MessageDeltaEvent</a></code>
- <code><a href="./src/resources/messages/messages.ts">MessageDeltaUsage</a></code>
- <code><a href="./src/resources/messages/messages.ts">MessageParam</a></code>
- <code><a href="./src/resources/messages/messages.ts">MessageTokensCount</a></code>
- <code><a href="./src/resources/messages/messages.ts">Metadata</a></code>
- <code><a href="./src/resources/messages/messages.ts">Model</a></code>
- <code><a href="./src/resources/messages/messages.ts">OutputConfig</a></code>
- <code><a href="./src/resources/messages/messages.ts">OutputTokensDetails</a></code>
- <code><a href="./src/resources/messages/messages.ts">PlainTextSource</a></code>
- <code><a href="./src/resources/messages/messages.ts">RawContentBlockDelta</a></code>
- <code><a href="./src/resources/messages/messages.ts">RawContentBlockDeltaEvent</a></code>
- <code><a href="./src/resources/messages/messages.ts">RawContentBlockStartEvent</a></code>
- <code><a href="./src/resources/messages/messages.ts">RawContentBlockStopEvent</a></code>
- <code><a href="./src/resources/messages/messages.ts">RawMessageDeltaEvent</a></code>
- <code><a href="./src/resources/messages/messages.ts">RawMessageStartEvent</a></code>
- <code><a href="./src/resources/messages/messages.ts">RawMessageStopEvent</a></code>
- <code><a href="./src/resources/messages/messages.ts">RawMessageStreamEvent</a></code>
- <code><a href="./src/resources/messages/messages.ts">RedactedThinkingBlock</a></code>
- <code><a href="./src/resources/messages/messages.ts">RedactedThinkingBlockParam</a></code>
- <code><a href="./src/resources/messages/messages.ts">RefusalStopDetails</a></code>
- <code><a href="./src/resources/messages/messages.ts">SchemaCompilationRateLimitExceededErrorDetails</a></code>
- <code><a href="./src/resources/messages/messages.ts">SearchResultBlockParam</a></code>
- <code><a href="./src/resources/messages/messages.ts">ServerToolCaller</a></code>
- <code><a href="./src/resources/messages/messages.ts">ServerToolCaller20260120</a></code>
- <code><a href="./src/resources/messages/messages.ts">ServerToolUsage</a></code>
- <code><a href="./src/resources/messages/messages.ts">ServerToolUseBlock</a></code>
- <code><a href="./src/resources/messages/messages.ts">ServerToolUseBlockParam</a></code>
- <code><a href="./src/resources/messages/messages.ts">SignatureDelta</a></code>
- <code><a href="./src/resources/messages/messages.ts">SkillParams</a></code>
- <code><a href="./src/resources/messages/messages.ts">StopReason</a></code>
- <code><a href="./src/resources/messages/messages.ts">SystemMessageParam</a></code>
- <code><a href="./src/resources/messages/messages.ts">TextBlock</a></code>
- <code><a href="./src/resources/messages/messages.ts">TextBlockParam</a></code>
- <code><a href="./src/resources/messages/messages.ts">TextCitation</a></code>
- <code><a href="./src/resources/messages/messages.ts">TextCitationParam</a></code>
- <code><a href="./src/resources/messages/messages.ts">TextDelta</a></code>
- <code><a href="./src/resources/messages/messages.ts">TextEditorCodeExecutionCreateResultBlock</a></code>
- <code><a href="./src/resources/messages/messages.ts">TextEditorCodeExecutionCreateResultBlockParam</a></code>
- <code><a href="./src/resources/messages/messages.ts">TextEditorCodeExecutionStrReplaceResultBlock</a></code>
- <code><a href="./src/resources/messages/messages.ts">TextEditorCodeExecutionStrReplaceResultBlockParam</a></code>
- <code><a href="./src/resources/messages/messages.ts">TextEditorCodeExecutionToolResultBlock</a></code>
- <code><a href="./src/resources/messages/messages.ts">TextEditorCodeExecutionToolResultBlockParam</a></code>
- <code><a href="./src/resources/messages/messages.ts">TextEditorCodeExecutionToolResultErrorCode</a></code>
- <code><a href="./src/resources/messages/messages.ts">TextEditorCodeExecutionToolResultErrorObject</a></code>
- <code><a href="./src/resources/messages/messages.ts">TextEditorCodeExecutionToolResultErrorParam</a></code>
- <code><a href="./src/resources/messages/messages.ts">TextEditorCodeExecutionViewResultBlock</a></code>
- <code><a href="./src/resources/messages/messages.ts">TextEditorCodeExecutionViewResultBlockParam</a></code>
- <code><a href="./src/resources/messages/messages.ts">ThinkingBlock</a></code>
- <code><a href="./src/resources/messages/messages.ts">ThinkingBlockParam</a></code>
- <code><a href="./src/resources/messages/messages.ts">ThinkingConfigAdaptive</a></code>
- <code><a href="./src/resources/messages/messages.ts">ThinkingConfigBetweenTools</a></code>
- <code><a href="./src/resources/messages/messages.ts">ThinkingConfigDisabled</a></code>
- <code><a href="./src/resources/messages/messages.ts">ThinkingConfigEnabled</a></code>
- <code><a href="./src/resources/messages/messages.ts">ThinkingConfigParam</a></code>
- <code><a href="./src/resources/messages/messages.ts">ThinkingDelta</a></code>
- <code><a href="./src/resources/messages/messages.ts">ThreadAlreadyContinuedErrorDetails</a></code>
- <code><a href="./src/resources/messages/messages.ts">ThreadContinueInFlightErrorDetails</a></code>
- <code><a href="./src/resources/messages/messages.ts">ThreadFingerprintMismatchErrorDetails</a></code>
- <code><a href="./src/resources/messages/messages.ts">ThreadNotFoundErrorDetails</a></code>
- <code><a href="./src/resources/messages/messages.ts">ThreadUnsupportedFeatureName</a></code>
- <code><a href="./src/resources/messages/messages.ts">ThreadUnsupportedRequestErrorDetails</a></code>
- <code><a href="./src/resources/messages/messages.ts">Tool</a></code>
- <code><a href="./src/resources/messages/messages.ts">ToolBash20250124</a></code>
- <code><a href="./src/resources/messages/messages.ts">ToolChoice</a></code>
- <code><a href="./src/resources/messages/messages.ts">ToolChoiceAny</a></code>
- <code><a href="./src/resources/messages/messages.ts">ToolChoiceAuto</a></code>
- <code><a href="./src/resources/messages/messages.ts">ToolChoiceNone</a></code>
- <code><a href="./src/resources/messages/messages.ts">ToolChoiceTool</a></code>
- <code><a href="./src/resources/messages/messages.ts">ToolNameConflictErrorDetails</a></code>
- <code><a href="./src/resources/messages/messages.ts">ToolReferenceBlock</a></code>
- <code><a href="./src/resources/messages/messages.ts">ToolReferenceBlockParam</a></code>
- <code><a href="./src/resources/messages/messages.ts">ToolReferenceUnresolvedErrorDetails</a></code>
- <code><a href="./src/resources/messages/messages.ts">ToolResultBlockParam</a></code>
- <code><a href="./src/resources/messages/messages.ts">ToolSearchToolBm25_20251119</a></code>
- <code><a href="./src/resources/messages/messages.ts">ToolSearchToolRegex20251119</a></code>
- <code><a href="./src/resources/messages/messages.ts">ToolSearchToolResultBlock</a></code>
- <code><a href="./src/resources/messages/messages.ts">ToolSearchToolResultBlockParam</a></code>
- <code><a href="./src/resources/messages/messages.ts">ToolSearchToolResultErrorCode</a></code>
- <code><a href="./src/resources/messages/messages.ts">ToolSearchToolResultErrorObject</a></code>
- <code><a href="./src/resources/messages/messages.ts">ToolSearchToolResultErrorParam</a></code>
- <code><a href="./src/resources/messages/messages.ts">ToolSearchToolSearchResultBlock</a></code>
- <code><a href="./src/resources/messages/messages.ts">ToolSearchToolSearchResultBlockParam</a></code>
- <code><a href="./src/resources/messages/messages.ts">ToolTextEditor20250124</a></code>
- <code><a href="./src/resources/messages/messages.ts">ToolTextEditor20250429</a></code>
- <code><a href="./src/resources/messages/messages.ts">ToolTextEditor20250728</a></code>
- <code><a href="./src/resources/messages/messages.ts">ToolUnion</a></code>
- <code><a href="./src/resources/messages/messages.ts">ToolUseBlock</a></code>
- <code><a href="./src/resources/messages/messages.ts">ToolUseBlockParam</a></code>
- <code><a href="./src/resources/messages/messages.ts">ToolUseCaller</a></code>
- <code><a href="./src/resources/messages/messages.ts">ToolsetToolUseBlock</a></code>
- <code><a href="./src/resources/messages/messages.ts">URLImageSource</a></code>
- <code><a href="./src/resources/messages/messages.ts">URLPDFSource</a></code>
- <code><a href="./src/resources/messages/messages.ts">Usage</a></code>
- <code><a href="./src/resources/messages/messages.ts">UserLocation</a></code>
- <code><a href="./src/resources/messages/messages.ts">UserMessageParam</a></code>
- <code><a href="./src/resources/messages/messages.ts">WaitTool20261101</a></code>
- <code><a href="./src/resources/messages/messages.ts">WebFetchBlock</a></code>
- <code><a href="./src/resources/messages/messages.ts">WebFetchBlockParam</a></code>
- <code><a href="./src/resources/messages/messages.ts">WebFetchTool20250910</a></code>
- <code><a href="./src/resources/messages/messages.ts">WebFetchTool20260209</a></code>
- <code><a href="./src/resources/messages/messages.ts">WebFetchTool20260309</a></code>
- <code><a href="./src/resources/messages/messages.ts">WebFetchTool20260318</a></code>
- <code><a href="./src/resources/messages/messages.ts">WebFetchToolResultBlock</a></code>
- <code><a href="./src/resources/messages/messages.ts">WebFetchToolResultBlockParam</a></code>
- <code><a href="./src/resources/messages/messages.ts">WebFetchToolResultErrorBlock</a></code>
- <code><a href="./src/resources/messages/messages.ts">WebFetchToolResultErrorBlockParam</a></code>
- <code><a href="./src/resources/messages/messages.ts">WebFetchToolResultErrorCode</a></code>
- <code><a href="./src/resources/messages/messages.ts">WebFetchURLSourceAll</a></code>
- <code><a href="./src/resources/messages/messages.ts">WebFetchURLSourceExcept</a></code>
- <code><a href="./src/resources/messages/messages.ts">WebFetchURLSourceNone</a></code>
- <code><a href="./src/resources/messages/messages.ts">WebFetchURLSourceOnly</a></code>
- <code><a href="./src/resources/messages/messages.ts">WebFetchURLSourceToolReference</a></code>
- <code><a href="./src/resources/messages/messages.ts">WebFetchURLSources</a></code>
- <code><a href="./src/resources/messages/messages.ts">WebSearchResultBlock</a></code>
- <code><a href="./src/resources/messages/messages.ts">WebSearchResultBlockParam</a></code>
- <code><a href="./src/resources/messages/messages.ts">WebSearchTool20250305</a></code>
- <code><a href="./src/resources/messages/messages.ts">WebSearchTool20260209</a></code>
- <code><a href="./src/resources/messages/messages.ts">WebSearchTool20260318</a></code>
- <code><a href="./src/resources/messages/messages.ts">WebSearchToolRequestErrorObject</a></code>
- <code><a href="./src/resources/messages/messages.ts">WebSearchToolResultBlock</a></code>
- <code><a href="./src/resources/messages/messages.ts">WebSearchToolResultBlockContent</a></code>
- <code><a href="./src/resources/messages/messages.ts">WebSearchToolResultBlockParam</a></code>
- <code><a href="./src/resources/messages/messages.ts">WebSearchToolResultBlockParamContent</a></code>
- <code><a href="./src/resources/messages/messages.ts">WebSearchToolResultErrorCode</a></code>
- <code><a href="./src/resources/messages/messages.ts">WebSearchToolResultErrorObject</a></code>
- <code><a href="./src/resources/messages/messages.ts">WebSearchToolResultError</a></code>
- <code><a href="./src/resources/messages/messages.ts">WebSearchToolRequestError</a></code>
- <code><a href="./src/resources/messages/messages.ts">CodeExecutionToolResultError</a></code>
- <code><a href="./src/resources/messages/messages.ts">BashCodeExecutionToolResultError</a></code>
- <code><a href="./src/resources/messages/messages.ts">TextEditorCodeExecutionToolResultError</a></code>
- <code><a href="./src/resources/messages/messages.ts">ToolSearchToolResultError</a></code>
- <code><a href="./src/resources/messages/messages.ts">ResponseToolUseBlockUnion</a></code>
- <code><a href="./src/resources/messages/messages.ts">ResponseBrowserToolUseBlock</a></code>
- <code><a href="./src/resources/messages/messages.ts">ResponseBrowserCloseTabToolUseBlock</a></code>
- <code><a href="./src/resources/messages/messages.ts">ResponseBrowserDoubleClickToolUseBlock</a></code>
- <code><a href="./src/resources/messages/messages.ts">ResponseBrowserFileUploadToolUseBlock</a></code>
- <code><a href="./src/resources/messages/messages.ts">ResponseBrowserFindToolUseBlock</a></code>
- <code><a href="./src/resources/messages/messages.ts">ResponseBrowserFormInputToolUseBlock</a></code>
- <code><a href="./src/resources/messages/messages.ts">ResponseBrowserGetPageTextToolUseBlock</a></code>
- <code><a href="./src/resources/messages/messages.ts">ResponseBrowserHoldKeyToolUseBlock</a></code>
- <code><a href="./src/resources/messages/messages.ts">ResponseBrowserHoverToolUseBlock</a></code>
- <code><a href="./src/resources/messages/messages.ts">ResponseBrowserJavascriptExecToolUseBlock</a></code>
- <code><a href="./src/resources/messages/messages.ts">ResponseBrowserKeyToolUseBlock</a></code>
- <code><a href="./src/resources/messages/messages.ts">ResponseBrowserLeftClickDragToolUseBlock</a></code>
- <code><a href="./src/resources/messages/messages.ts">ResponseBrowserLeftClickToolUseBlock</a></code>
- <code><a href="./src/resources/messages/messages.ts">ResponseBrowserLeftMouseDownToolUseBlock</a></code>
- <code><a href="./src/resources/messages/messages.ts">ResponseBrowserLeftMouseUpToolUseBlock</a></code>
- <code><a href="./src/resources/messages/messages.ts">ResponseBrowserListTabsToolUseBlock</a></code>
- <code><a href="./src/resources/messages/messages.ts">ResponseBrowserMiddleClickToolUseBlock</a></code>
- <code><a href="./src/resources/messages/messages.ts">ResponseBrowserMouseMoveToolUseBlock</a></code>
- <code><a href="./src/resources/messages/messages.ts">ResponseBrowserNavigateToolUseBlock</a></code>
- <code><a href="./src/resources/messages/messages.ts">ResponseBrowserNewTabToolUseBlock</a></code>
- <code><a href="./src/resources/messages/messages.ts">ResponseBrowserReadConsoleToolUseBlock</a></code>
- <code><a href="./src/resources/messages/messages.ts">ResponseBrowserReadNetworkToolUseBlock</a></code>
- <code><a href="./src/resources/messages/messages.ts">ResponseBrowserReadPageToolUseBlock</a></code>
- <code><a href="./src/resources/messages/messages.ts">ResponseBrowserRightClickToolUseBlock</a></code>
- <code><a href="./src/resources/messages/messages.ts">ResponseBrowserScreenshotToolUseBlock</a></code>
- <code><a href="./src/resources/messages/messages.ts">ResponseBrowserScrollToToolUseBlock</a></code>
- <code><a href="./src/resources/messages/messages.ts">ResponseBrowserScrollToolUseBlock</a></code>
- <code><a href="./src/resources/messages/messages.ts">ResponseBrowserSwitchTabToolUseBlock</a></code>
- <code><a href="./src/resources/messages/messages.ts">ResponseBrowserTripleClickToolUseBlock</a></code>
- <code><a href="./src/resources/messages/messages.ts">ResponseBrowserTypeToolUseBlock</a></code>
- <code><a href="./src/resources/messages/messages.ts">ResponseBrowserWaitToolUseBlock</a></code>
- <code><a href="./src/resources/messages/messages.ts">ResponseBrowserZoomToolUseBlock</a></code>
- <code><a href="./src/resources/messages/messages.ts">ResponseComputerToolUseBlock</a></code>
- <code><a href="./src/resources/messages/messages.ts">ResponseComputerCursorPositionToolUseBlock</a></code>
- <code><a href="./src/resources/messages/messages.ts">ResponseComputerDoubleClickToolUseBlock</a></code>
- <code><a href="./src/resources/messages/messages.ts">ResponseComputerHoldKeyToolUseBlock</a></code>
- <code><a href="./src/resources/messages/messages.ts">ResponseComputerKeyToolUseBlock</a></code>
- <code><a href="./src/resources/messages/messages.ts">ResponseComputerLeftClickDragToolUseBlock</a></code>
- <code><a href="./src/resources/messages/messages.ts">ResponseComputerLeftClickToolUseBlock</a></code>
- <code><a href="./src/resources/messages/messages.ts">ResponseComputerLeftMouseDownToolUseBlock</a></code>
- <code><a href="./src/resources/messages/messages.ts">ResponseComputerLeftMouseUpToolUseBlock</a></code>
- <code><a href="./src/resources/messages/messages.ts">ResponseComputerMiddleClickToolUseBlock</a></code>
- <code><a href="./src/resources/messages/messages.ts">ResponseComputerMouseMoveToolUseBlock</a></code>
- <code><a href="./src/resources/messages/messages.ts">ResponseComputerRightClickToolUseBlock</a></code>
- <code><a href="./src/resources/messages/messages.ts">ResponseComputerScreenshotToolUseBlock</a></code>
- <code><a href="./src/resources/messages/messages.ts">ResponseComputerScrollToolUseBlock</a></code>
- <code><a href="./src/resources/messages/messages.ts">ResponseComputerTripleClickToolUseBlock</a></code>
- <code><a href="./src/resources/messages/messages.ts">ResponseComputerTypeToolUseBlock</a></code>
- <code><a href="./src/resources/messages/messages.ts">ResponseComputerWaitToolUseBlock</a></code>
- <code><a href="./src/resources/messages/messages.ts">ResponseComputerZoomToolUseBlock</a></code>
- <code><a href="./src/resources/messages/messages.ts">MessageStreamEvent</a></code>
- <code><a href="./src/resources/messages/messages.ts">MessageStartEvent</a></code>
- <code><a href="./src/resources/messages/messages.ts">MessageDeltaEvent</a></code>
- <code><a href="./src/resources/messages/messages.ts">MessageStopEvent</a></code>
- <code><a href="./src/resources/messages/messages.ts">ContentBlockStartEvent</a></code>
- <code><a href="./src/resources/messages/messages.ts">ContentBlockDeltaEvent</a></code>
- <code><a href="./src/resources/messages/messages.ts">ContentBlockStopEvent</a></code>
- <code><a href="./src/resources/messages/messages.ts">AvailableToolsLimitExceededError</a></code>
- <code><a href="./src/resources/messages/messages.ts">CompactionBlockAmbiguousError</a></code>
- <code><a href="./src/resources/messages/messages.ts">CompactionBlockMisplacedError</a></code>
- <code><a href="./src/resources/messages/messages.ts">CompactionContentMismatchError</a></code>
- <code><a href="./src/resources/messages/messages.ts">CompactionIncompleteTurnError</a></code>
- <code><a href="./src/resources/messages/messages.ts">CompactionNothingToSummarizeError</a></code>
- <code><a href="./src/resources/messages/messages.ts">CompactionSignatureInvalidError</a></code>
- <code><a href="./src/resources/messages/messages.ts">CompactionTooManyToolReferencesError</a></code>
- <code><a href="./src/resources/messages/messages.ts">CompactionToolChangesMismatchError</a></code>
- <code><a href="./src/resources/messages/messages.ts">DocumentTextLimitExceededError</a></code>
- <code><a href="./src/resources/messages/messages.ts">ImageDimensionsTooLargeError</a></code>
- <code><a href="./src/resources/messages/messages.ts">MediaDownloadFailedError</a></code>
- <code><a href="./src/resources/messages/messages.ts">MediaProcessingFailedError</a></code>
- <code><a href="./src/resources/messages/messages.ts">ThreadAlreadyContinuedError</a></code>
- <code><a href="./src/resources/messages/messages.ts">ThreadContinueInFlightError</a></code>
- <code><a href="./src/resources/messages/messages.ts">ThreadFingerprintMismatchError</a></code>
- <code><a href="./src/resources/messages/messages.ts">ThreadUnsupportedRequestError</a></code>
- <code><a href="./src/resources/messages/messages.ts">ToolNameConflictError</a></code>
- <code><a href="./src/resources/messages/messages.ts">ToolReferenceUnresolvedError</a></code>
- <code><a href="./src/resources/messages/messages.ts">ThreadNotFoundError</a></code>
- <code><a href="./src/resources/messages/messages.ts">SchemaCompilationRateLimitExceededError</a></code>
- <code><a href="./src/resources/messages/messages.ts">CompactionUnavailableError</a></code>

Methods:

- <code title="post /v1/messages">client.messages.<a href="./src/resources/messages/messages.ts">create</a>({ ...params }) -> Message</code>
- <code title="post /v1/messages/count_tokens">client.messages.<a href="./src/resources/messages/messages.ts">countTokens</a>({ ...params }) -> MessageTokensCount</code>
- <code>client.messages.<a href="./src/resources/messages.ts">stream</a>(body, options?) -> MessageStream</code>

## Batches

Types:

- <code><a href="./src/resources/messages/batches.ts">DeletedMessageBatch</a></code>
- <code><a href="./src/resources/messages/batches.ts">MessageBatch</a></code>
- <code><a href="./src/resources/messages/batches.ts">MessageBatchCanceledResult</a></code>
- <code><a href="./src/resources/messages/batches.ts">MessageBatchErroredResult</a></code>
- <code><a href="./src/resources/messages/batches.ts">MessageBatchExpiredResult</a></code>
- <code><a href="./src/resources/messages/batches.ts">MessageBatchIndividualResponse</a></code>
- <code><a href="./src/resources/messages/batches.ts">MessageBatchRequestCounts</a></code>
- <code><a href="./src/resources/messages/batches.ts">MessageBatchResult</a></code>
- <code><a href="./src/resources/messages/batches.ts">MessageBatchSucceededResult</a></code>

Methods:

- <code title="post /v1/messages/batches">client.messages.batches.<a href="./src/resources/messages/batches.ts">create</a>({ ...params }) -> MessageBatch</code>
- <code title="get /v1/messages/batches/{message_batch_id}">client.messages.batches.<a href="./src/resources/messages/batches.ts">retrieve</a>(messageBatchID, { ...params }) -> MessageBatch</code>
- <code title="get /v1/messages/batches">client.messages.batches.<a href="./src/resources/messages/batches.ts">list</a>({ ...params }) -> MessageBatchesPage</code>
- <code title="delete /v1/messages/batches/{message_batch_id}">client.messages.batches.<a href="./src/resources/messages/batches.ts">delete</a>(messageBatchID, { ...params }) -> DeletedMessageBatch</code>
- <code title="post /v1/messages/batches/{message_batch_id}/cancel">client.messages.batches.<a href="./src/resources/messages/batches.ts">cancel</a>(messageBatchID, { ...params }) -> MessageBatch</code>
- <code title="get /v1/messages/batches/{message_batch_id}/results">client.messages.batches.<a href="./src/resources/messages/batches.ts">results</a>(messageBatchID, { ...params }) -> MessageBatchIndividualResponse</code>

# Models

Types:

- <code><a href="./src/resources/models.ts">CapabilitySupport</a></code>
- <code><a href="./src/resources/models.ts">ContextManagementCapability</a></code>
- <code><a href="./src/resources/models.ts">EffortCapability</a></code>
- <code><a href="./src/resources/models.ts">ModelCapabilities</a></code>
- <code><a href="./src/resources/models.ts">ModelInfo</a></code>
- <code><a href="./src/resources/models.ts">ModelLine</a></code>
- <code><a href="./src/resources/models.ts">ServerToolsCapability</a></code>
- <code><a href="./src/resources/models.ts">ThinkingCapability</a></code>
- <code><a href="./src/resources/models.ts">ThinkingTypes</a></code>

Methods:

- <code title="get /v1/models/{model_id}">client.models.<a href="./src/resources/models.ts">retrieve</a>(modelID, { ...params }) -> ModelInfo</code>
- <code title="get /v1/models">client.models.<a href="./src/resources/models.ts">list</a>({ ...params }) -> ModelInfosPage</code>

# Files

Types:

- <code><a href="./src/resources/files.ts">DeletedFile</a></code>
- <code><a href="./src/resources/files.ts">FileExpiredErrorDetails</a></code>
- <code><a href="./src/resources/files.ts">FileMetadata</a></code>
- <code><a href="./src/resources/files.ts">FileNotDownloadableErrorDetails</a></code>
- <code><a href="./src/resources/files.ts">StorageQuotaExceededErrorDetails</a></code>
- <code><a href="./src/resources/files.ts">FileNotDownloadableError</a></code>
- <code><a href="./src/resources/files.ts">StorageQuotaExceededError</a></code>
- <code><a href="./src/resources/files.ts">FileExpiredError</a></code>

Methods:

- <code title="get /v1/files">client.files.<a href="./src/resources/files.ts">list</a>({ ...params }) -> FileMetadataPageCursor</code>
- <code title="delete /v1/files/{file_id}">client.files.<a href="./src/resources/files.ts">delete</a>(fileID, { ...params }) -> DeletedFile</code>
- <code title="get /v1/files/{file_id}/content">client.files.<a href="./src/resources/files.ts">download</a>(fileID, { ...params }) -> Response</code>
- <code title="get /v1/files/{file_id}">client.files.<a href="./src/resources/files.ts">retrieveMetadata</a>(fileID, { ...params }) -> FileMetadata</code>
- <code title="post /v1/files">client.files.<a href="./src/resources/files.ts">upload</a>({ ...params }) -> FileMetadata</code>

# Skills

Types:

- <code><a href="./src/resources/skills/skills.ts">DeletedSkill</a></code>
- <code><a href="./src/resources/skills/skills.ts">Skill</a></code>
- <code><a href="./src/resources/skills/skills.ts">SkillReadBlockedUndecryptableErrorDetails</a></code>
- <code><a href="./src/resources/skills/skills.ts">SkillSource</a></code>
- <code><a href="./src/resources/skills/skills.ts">SkillReadBlockedUndecryptableError</a></code>

Methods:

- <code title="post /v1/skills">client.skills.<a href="./src/resources/skills/skills.ts">create</a>({ ...params }) -> Skill</code>
- <code title="get /v1/skills/{skill_id}">client.skills.<a href="./src/resources/skills/skills.ts">retrieve</a>(skillID, { ...params }) -> Skill</code>
- <code title="get /v1/skills">client.skills.<a href="./src/resources/skills/skills.ts">list</a>({ ...params }) -> SkillsPageCursor</code>
- <code title="delete /v1/skills/{skill_id}">client.skills.<a href="./src/resources/skills/skills.ts">delete</a>(skillID, { ...params }) -> DeletedSkill</code>

## Versions

Types:

- <code><a href="./src/resources/skills/versions.ts">DeletedSkillVersion</a></code>
- <code><a href="./src/resources/skills/versions.ts">SkillVersion</a></code>

Methods:

- <code title="post /v1/skills/{skill_id}/versions">client.skills.versions.<a href="./src/resources/skills/versions.ts">create</a>(skillID, { ...params }) -> SkillVersion</code>
- <code title="get /v1/skills/{skill_id}/versions/{version}">client.skills.versions.<a href="./src/resources/skills/versions.ts">retrieve</a>(version, { ...params }) -> SkillVersion</code>
- <code title="get /v1/skills/{skill_id}/versions">client.skills.versions.<a href="./src/resources/skills/versions.ts">list</a>(skillID, { ...params }) -> SkillVersionsPageCursor</code>
- <code title="delete /v1/skills/{skill_id}/versions/{version}">client.skills.versions.<a href="./src/resources/skills/versions.ts">delete</a>(version, { ...params }) -> DeletedSkillVersion</code>

# UserProfiles

Types:

- <code><a href="./src/resources/user-profiles/user-profiles.ts">DeletedUserProfile</a></code>
- <code><a href="./src/resources/user-profiles/user-profiles.ts">UserProfile</a></code>
- <code><a href="./src/resources/user-profiles/user-profiles.ts">UserProfileAccessType</a></code>
- <code><a href="./src/resources/user-profiles/user-profiles.ts">UserProfileBillingNotAuthorizedErrorDetails</a></code>
- <code><a href="./src/resources/user-profiles/user-profiles.ts">UserProfileCyberProgram</a></code>
- <code><a href="./src/resources/user-profiles/user-profiles.ts">UserProfileCyberRequirements</a></code>
- <code><a href="./src/resources/user-profiles/user-profiles.ts">UserProfileCyberTier</a></code>
- <code><a href="./src/resources/user-profiles/user-profiles.ts">UserProfileEfsFeature</a></code>
- <code><a href="./src/resources/user-profiles/user-profiles.ts">UserProfileEfsProgram</a></code>
- <code><a href="./src/resources/user-profiles/user-profiles.ts">UserProfileEnforcementAction</a></code>
- <code><a href="./src/resources/user-profiles/user-profiles.ts">UserProfileEnforcementActionBan</a></code>
- <code><a href="./src/resources/user-profiles/user-profiles.ts">UserProfileEnforcementActionNextStep</a></code>
- <code><a href="./src/resources/user-profiles/user-profiles.ts">UserProfileEnforcementActionReason</a></code>
- <code><a href="./src/resources/user-profiles/user-profiles.ts">UserProfileEnforcementActionRestriction</a></code>
- <code><a href="./src/resources/user-profiles/user-profiles.ts">UserProfileEnforcementStatus</a></code>
- <code><a href="./src/resources/user-profiles/user-profiles.ts">UserProfileExternalUserAccountStatus</a></code>
- <code><a href="./src/resources/user-profiles/user-profiles.ts">UserProfileExternalUserDetails</a></code>
- <code><a href="./src/resources/user-profiles/user-profiles.ts">UserProfileExternalUserDetailsParams</a></code>
- <code><a href="./src/resources/user-profiles/user-profiles.ts">UserProfileExternalUserEntityType</a></code>
- <code><a href="./src/resources/user-profiles/user-profiles.ts">UserProfileListOrder</a></code>
- <code><a href="./src/resources/user-profiles/user-profiles.ts">UserProfileListOrderBy</a></code>
- <code><a href="./src/resources/user-profiles/user-profiles.ts">UserProfileNotBillableErrorDetails</a></code>
- <code><a href="./src/resources/user-profiles/user-profiles.ts">UserProfileNotFoundErrorDetails</a></code>
- <code><a href="./src/resources/user-profiles/user-profiles.ts">UserProfileProgramStatus</a></code>
- <code><a href="./src/resources/user-profiles/user-profiles.ts">UserProfilePrograms</a></code>
- <code><a href="./src/resources/user-profiles/user-profiles.ts">UserProfileRequiredErrorDetails</a></code>
- <code><a href="./src/resources/user-profiles/user-profiles.ts">UserProfileNotFoundError</a></code>
- <code><a href="./src/resources/user-profiles/user-profiles.ts">UserProfileRequiredError</a></code>
- <code><a href="./src/resources/user-profiles/user-profiles.ts">UserProfileBillingNotAuthorizedError</a></code>
- <code><a href="./src/resources/user-profiles/user-profiles.ts">UserProfileNotBillableError</a></code>

Methods:

- <code title="post /v1/user_profiles">client.userProfiles.<a href="./src/resources/user-profiles/user-profiles.ts">create</a>({ ...params }) -> UserProfile</code>
- <code title="get /v1/user_profiles/{user_profile_id}">client.userProfiles.<a href="./src/resources/user-profiles/user-profiles.ts">retrieve</a>(userProfileID, { ...params }) -> UserProfile</code>
- <code title="post /v1/user_profiles/{user_profile_id}">client.userProfiles.<a href="./src/resources/user-profiles/user-profiles.ts">update</a>(userProfileID, { ...params }) -> UserProfile</code>
- <code title="get /v1/user_profiles">client.userProfiles.<a href="./src/resources/user-profiles/user-profiles.ts">list</a>({ ...params }) -> UserProfilesPageCursor</code>
- <code title="delete /v1/user_profiles/{user_profile_id}">client.userProfiles.<a href="./src/resources/user-profiles/user-profiles.ts">delete</a>(userProfileID, { ...params }) -> DeletedUserProfile</code>

## ActionURLs

Types:

- <code><a href="./src/resources/user-profiles/action-urls.ts">UserProfileActionURL</a></code>
- <code><a href="./src/resources/user-profiles/action-urls.ts">UserProfileEnrollEndUserAction</a></code>

Methods:

- <code title="post /v1/user_profiles/{user_profile_id}/action_urls">client.userProfiles.actionURLs.<a href="./src/resources/user-profiles/action-urls.ts">create</a>(userProfileID, { ...params }) -> UserProfileActionURL</code>

# Organization

Types:

- <code><a href="./src/resources/organization/organization.ts">APIKeyRequesterUnconfirmedErrorDetails</a></code>
- <code><a href="./src/resources/organization/organization.ts">ChangeOutcomeUnknownErrorDetails</a></code>
- <code><a href="./src/resources/organization/organization.ts">ConcurrentMembershipChangeErrorDetails</a></code>
- <code><a href="./src/resources/organization/organization.ts">OrgMemberLimitExceededErrorDetails</a></code>
- <code><a href="./src/resources/organization/organization.ts">OrganizationInfo</a></code>
- <code><a href="./src/resources/organization/organization.ts">OrganizationRole</a></code>
- <code><a href="./src/resources/organization/organization.ts">RBACRoleNotFoundErrorDetails</a></code>
- <code><a href="./src/resources/organization/organization.ts">OrgMemberLimitExceededError</a></code>
- <code><a href="./src/resources/organization/organization.ts">APIKeyRequesterUnconfirmedError</a></code>
- <code><a href="./src/resources/organization/organization.ts">RBACRoleNotFoundError</a></code>
- <code><a href="./src/resources/organization/organization.ts">ConcurrentMembershipChangeError</a></code>
- <code><a href="./src/resources/organization/organization.ts">ChangeOutcomeUnknownError</a></code>

Methods:

- <code title="get /v1/organizations/me">client.organization.<a href="./src/resources/organization/organization.ts">retrieve</a>() -> OrganizationInfo</code>

## APIKeys

Types:

- <code><a href="./src/resources/organization/api-keys.ts">APIKey</a></code>
- <code><a href="./src/resources/organization/api-keys.ts">APIKeyCreatedBy</a></code>
- <code><a href="./src/resources/organization/api-keys.ts">APIKeyOrganizationScope</a></code>
- <code><a href="./src/resources/organization/api-keys.ts">APIKeyServiceAccountActor</a></code>
- <code><a href="./src/resources/organization/api-keys.ts">APIKeyType</a></code>
- <code><a href="./src/resources/organization/api-keys.ts">APIKeyUserActor</a></code>
- <code><a href="./src/resources/organization/api-keys.ts">APIKeyWorkspaceScope</a></code>
- <code><a href="./src/resources/organization/api-keys.ts">OrgAPIKeyLimitExceededErrorDetails</a></code>
- <code><a href="./src/resources/organization/api-keys.ts">WorkspaceAPIKeyLimitExceededErrorDetails</a></code>
- <code><a href="./src/resources/organization/api-keys.ts">OrgAPIKeyLimitExceededError</a></code>
- <code><a href="./src/resources/organization/api-keys.ts">WorkspaceAPIKeyLimitExceededError</a></code>

Methods:

- <code title="get /v1/organizations/api_keys/{api_key_id}">client.organization.apiKeys.<a href="./src/resources/organization/api-keys.ts">retrieve</a>(apiKeyID) -> APIKey</code>
- <code title="post /v1/organizations/api_keys/{api_key_id}">client.organization.apiKeys.<a href="./src/resources/organization/api-keys.ts">update</a>(apiKeyID, { ...params }) -> APIKey</code>
- <code title="get /v1/organizations/api_keys">client.organization.apiKeys.<a href="./src/resources/organization/api-keys.ts">list</a>({ ...params }) -> APIKeysPage</code>

## ExternalKeys

Types:

- <code><a href="./src/resources/organization/external-keys.ts">AWSExternalKeyConfig</a></code>
- <code><a href="./src/resources/organization/external-keys.ts">AzureExternalKeyConfig</a></code>
- <code><a href="./src/resources/organization/external-keys.ts">AzureExternalKeyConfigParam</a></code>
- <code><a href="./src/resources/organization/external-keys.ts">ExternalKey</a></code>
- <code><a href="./src/resources/organization/external-keys.ts">ExternalKeyAttachedAttachment</a></code>
- <code><a href="./src/resources/organization/external-keys.ts">ExternalKeyChangedErrorDetails</a></code>
- <code><a href="./src/resources/organization/external-keys.ts">ExternalKeyInWorkspacePolicyErrorDetails</a></code>
- <code><a href="./src/resources/organization/external-keys.ts">ExternalKeyUnattachedAttachment</a></code>
- <code><a href="./src/resources/organization/external-keys.ts">ExternalKeyValidationFailedErrorDetails</a></code>
- <code><a href="./src/resources/organization/external-keys.ts">ExternalKeyValidationTimedOutErrorDetails</a></code>
- <code><a href="./src/resources/organization/external-keys.ts">GCPExternalKeyConfig</a></code>
- <code><a href="./src/resources/organization/external-keys.ts">ExternalKeyDeleteResponse</a></code>
- <code><a href="./src/resources/organization/external-keys.ts">ExternalKeyValidateResponse</a></code>
- <code><a href="./src/resources/organization/external-keys.ts">ExternalKeyInWorkspacePolicyError</a></code>
- <code><a href="./src/resources/organization/external-keys.ts">ExternalKeyValidationFailedError</a></code>
- <code><a href="./src/resources/organization/external-keys.ts">ExternalKeyValidationTimedOutError</a></code>
- <code><a href="./src/resources/organization/external-keys.ts">ExternalKeyChangedError</a></code>

Methods:

- <code title="post /v1/organizations/external_keys">client.organization.externalKeys.<a href="./src/resources/organization/external-keys.ts">create</a>({ ...params }) -> ExternalKey</code>
- <code title="get /v1/organizations/external_keys/{external_key_id}">client.organization.externalKeys.<a href="./src/resources/organization/external-keys.ts">retrieve</a>(externalKeyID) -> ExternalKey</code>
- <code title="post /v1/organizations/external_keys/{external_key_id}">client.organization.externalKeys.<a href="./src/resources/organization/external-keys.ts">update</a>(externalKeyID, { ...params }) -> ExternalKey</code>
- <code title="get /v1/organizations/external_keys">client.organization.externalKeys.<a href="./src/resources/organization/external-keys.ts">list</a>({ ...params }) -> ExternalKeysPageCursor</code>
- <code title="delete /v1/organizations/external_keys/{external_key_id}">client.organization.externalKeys.<a href="./src/resources/organization/external-keys.ts">delete</a>(externalKeyID) -> ExternalKeyDeleteResponse</code>
- <code title="post /v1/organizations/external_keys/{external_key_id}/validate">client.organization.externalKeys.<a href="./src/resources/organization/external-keys.ts">validate</a>(externalKeyID) -> ExternalKeyValidateResponse</code>

## Federation

### Issuers

Types:

- <code><a href="./src/resources/organization/federation/issuers.ts">FederationIssuer</a></code>
- <code><a href="./src/resources/organization/federation/issuers.ts">FederationIssuerPollStatus</a></code>
- <code><a href="./src/resources/organization/federation/issuers.ts">JWKSDiscovery</a></code>
- <code><a href="./src/resources/organization/federation/issuers.ts">JWKSExplicitURL</a></code>
- <code><a href="./src/resources/organization/federation/issuers.ts">JWKSInline</a></code>

Methods:

- <code title="post /v1/organizations/federation_issuers">client.organization.federation.issuers.<a href="./src/resources/organization/federation/issuers.ts">create</a>({ ...params }) -> FederationIssuer</code>
- <code title="get /v1/organizations/federation_issuers/{federation_issuer_id}">client.organization.federation.issuers.<a href="./src/resources/organization/federation/issuers.ts">retrieve</a>(federationIssuerID) -> FederationIssuer</code>
- <code title="post /v1/organizations/federation_issuers/{federation_issuer_id}">client.organization.federation.issuers.<a href="./src/resources/organization/federation/issuers.ts">update</a>(federationIssuerID, { ...params }) -> FederationIssuer</code>
- <code title="get /v1/organizations/federation_issuers">client.organization.federation.issuers.<a href="./src/resources/organization/federation/issuers.ts">list</a>({ ...params }) -> FederationIssuersPageCursor</code>
- <code title="post /v1/organizations/federation_issuers/{federation_issuer_id}/archive">client.organization.federation.issuers.<a href="./src/resources/organization/federation/issuers.ts">archive</a>(federationIssuerID) -> FederationIssuer</code>

### Rules

Types:

- <code><a href="./src/resources/organization/federation/rules/rules.ts">FederationRule</a></code>
- <code><a href="./src/resources/organization/federation/rules/rules.ts">FederationRuleMatch</a></code>
- <code><a href="./src/resources/organization/federation/rules/rules.ts">FederationRuleWorkspace</a></code>
- <code><a href="./src/resources/organization/federation/rules/rules.ts">ServiceAccountTarget</a></code>

Methods:

- <code title="post /v1/organizations/federation_rules">client.organization.federation.rules.<a href="./src/resources/organization/federation/rules/rules.ts">create</a>({ ...params }) -> FederationRule</code>
- <code title="get /v1/organizations/federation_rules/{federation_rule_id}">client.organization.federation.rules.<a href="./src/resources/organization/federation/rules/rules.ts">retrieve</a>(federationRuleID) -> FederationRule</code>
- <code title="post /v1/organizations/federation_rules/{federation_rule_id}">client.organization.federation.rules.<a href="./src/resources/organization/federation/rules/rules.ts">update</a>(federationRuleID, { ...params }) -> FederationRule</code>
- <code title="get /v1/organizations/federation_rules">client.organization.federation.rules.<a href="./src/resources/organization/federation/rules/rules.ts">list</a>({ ...params }) -> FederationRulesPageCursor</code>
- <code title="post /v1/organizations/federation_rules/{federation_rule_id}/archive">client.organization.federation.rules.<a href="./src/resources/organization/federation/rules/rules.ts">archive</a>(federationRuleID) -> FederationRule</code>

#### Workspaces

Types:

- <code><a href="./src/resources/organization/federation/rules/workspaces.ts">WorkspaceRemoveResponse</a></code>

Methods:

- <code title="get /v1/organizations/federation_rules/{federation_rule_id}/workspaces">client.organization.federation.rules.workspaces.<a href="./src/resources/organization/federation/rules/workspaces.ts">list</a>(federationRuleID, { ...params }) -> FederationRuleWorkspacesPageCursor</code>
- <code title="post /v1/organizations/federation_rules/{federation_rule_id}/workspaces">client.organization.federation.rules.workspaces.<a href="./src/resources/organization/federation/rules/workspaces.ts">add</a>(federationRuleID, { ...params }) -> FederationRuleWorkspace</code>
- <code title="delete /v1/organizations/federation_rules/{federation_rule_id}/workspaces/{workspace_id}">client.organization.federation.rules.workspaces.<a href="./src/resources/organization/federation/rules/workspaces.ts">remove</a>(workspaceID, { ...params }) -> WorkspaceRemoveResponse</code>

## Invites

Types:

- <code><a href="./src/resources/organization/invites.ts">AlreadyMemberErrorDetails</a></code>
- <code><a href="./src/resources/organization/invites.ts">CannotInviteEmailsWithUnverifiedDomainsErrorDetails</a></code>
- <code><a href="./src/resources/organization/invites.ts">EmailDomainNotAllowedErrorDetails</a></code>
- <code><a href="./src/resources/organization/invites.ts">InviteAlreadyExistsErrorDetails</a></code>
- <code><a href="./src/resources/organization/invites.ts">OrganizationInvite</a></code>
- <code><a href="./src/resources/organization/invites.ts">InviteDeleteResponse</a></code>
- <code><a href="./src/resources/organization/invites.ts">AlreadyMemberError</a></code>
- <code><a href="./src/resources/organization/invites.ts">CannotInviteEmailsWithUnverifiedDomainsError</a></code>
- <code><a href="./src/resources/organization/invites.ts">EmailDomainNotAllowedError</a></code>
- <code><a href="./src/resources/organization/invites.ts">InviteAlreadyExistsError</a></code>

Methods:

- <code title="post /v1/organizations/invites">client.organization.invites.<a href="./src/resources/organization/invites.ts">create</a>({ ...params }) -> OrganizationInvite</code>
- <code title="get /v1/organizations/invites/{invite_id}">client.organization.invites.<a href="./src/resources/organization/invites.ts">retrieve</a>(inviteID) -> OrganizationInvite</code>
- <code title="get /v1/organizations/invites">client.organization.invites.<a href="./src/resources/organization/invites.ts">list</a>({ ...params }) -> OrganizationInvitesPage</code>
- <code title="delete /v1/organizations/invites/{invite_id}">client.organization.invites.<a href="./src/resources/organization/invites.ts">delete</a>(inviteID) -> InviteDeleteResponse</code>

## ServiceAccounts

Types:

- <code><a href="./src/resources/organization/service-accounts/service-accounts.ts">ServiceAccount</a></code>
- <code><a href="./src/resources/organization/service-accounts/service-accounts.ts">ServiceAccountWorkspaceMember</a></code>

Methods:

- <code title="post /v1/organizations/service_accounts">client.organization.serviceAccounts.<a href="./src/resources/organization/service-accounts/service-accounts.ts">create</a>({ ...params }) -> ServiceAccount</code>
- <code title="get /v1/organizations/service_accounts/{service_account_id}">client.organization.serviceAccounts.<a href="./src/resources/organization/service-accounts/service-accounts.ts">retrieve</a>(serviceAccountID) -> ServiceAccount</code>
- <code title="post /v1/organizations/service_accounts/{service_account_id}">client.organization.serviceAccounts.<a href="./src/resources/organization/service-accounts/service-accounts.ts">update</a>(serviceAccountID, { ...params }) -> ServiceAccount</code>
- <code title="get /v1/organizations/service_accounts">client.organization.serviceAccounts.<a href="./src/resources/organization/service-accounts/service-accounts.ts">list</a>({ ...params }) -> ServiceAccountsPageCursor</code>
- <code title="post /v1/organizations/service_accounts/{service_account_id}/archive">client.organization.serviceAccounts.<a href="./src/resources/organization/service-accounts/service-accounts.ts">archive</a>(serviceAccountID) -> ServiceAccount</code>

### Workspaces

Types:

- <code><a href="./src/resources/organization/service-accounts/workspaces.ts">WorkspaceRemoveResponse</a></code>

Methods:

- <code title="get /v1/organizations/service_accounts/{service_account_id}/workspaces">client.organization.serviceAccounts.workspaces.<a href="./src/resources/organization/service-accounts/workspaces.ts">list</a>(serviceAccountID, { ...params }) -> ServiceAccountWorkspaceMembersPageCursor</code>
- <code title="post /v1/organizations/service_accounts/{service_account_id}/workspaces">client.organization.serviceAccounts.workspaces.<a href="./src/resources/organization/service-accounts/workspaces.ts">add</a>(serviceAccountID, { ...params }) -> ServiceAccountWorkspaceMember</code>
- <code title="delete /v1/organizations/service_accounts/{service_account_id}/workspaces/{workspace_id}">client.organization.serviceAccounts.workspaces.<a href="./src/resources/organization/service-accounts/workspaces.ts">remove</a>(workspaceID, { ...params }) -> WorkspaceRemoveResponse</code>

## Users

Types:

- <code><a href="./src/resources/organization/users.ts">CannotRemoveLastMemberErrorDetails</a></code>
- <code><a href="./src/resources/organization/users.ts">OrganizationUser</a></code>
- <code><a href="./src/resources/organization/users.ts">UserRemoveResponse</a></code>
- <code><a href="./src/resources/organization/users.ts">CannotRemoveLastMemberError</a></code>

Methods:

- <code title="get /v1/organizations/users/{user_id}">client.organization.users.<a href="./src/resources/organization/users.ts">retrieve</a>(userID) -> OrganizationUser</code>
- <code title="post /v1/organizations/users/{user_id}">client.organization.users.<a href="./src/resources/organization/users.ts">update</a>(userID, { ...params }) -> OrganizationUser</code>
- <code title="get /v1/organizations/users">client.organization.users.<a href="./src/resources/organization/users.ts">list</a>({ ...params }) -> OrganizationUsersPage</code>
- <code title="delete /v1/organizations/users/{user_id}">client.organization.users.<a href="./src/resources/organization/users.ts">remove</a>(userID) -> UserRemoveResponse</code>

## Workspaces

Types:

- <code><a href="./src/resources/organization/workspaces/workspaces.ts">AllowedInferenceGeo</a></code>
- <code><a href="./src/resources/organization/workspaces/workspaces.ts">BAAConfirmationRequiredErrorDetails</a></code>
- <code><a href="./src/resources/organization/workspaces/workspaces.ts">DataResidency</a></code>
- <code><a href="./src/resources/organization/workspaces/workspaces.ts">DataResidencyCreateConfig</a></code>
- <code><a href="./src/resources/organization/workspaces/workspaces.ts">DataResidencyUpdateConfig</a></code>
- <code><a href="./src/resources/organization/workspaces/workspaces.ts">KeyProfileMismatchErrorDetails</a></code>
- <code><a href="./src/resources/organization/workspaces/workspaces.ts">NoBillingWorkspaceRole</a></code>
- <code><a href="./src/resources/organization/workspaces/workspaces.ts">StorageAttachedDuringArchiveErrorDetails</a></code>
- <code><a href="./src/resources/organization/workspaces/workspaces.ts">StorageProfileMismatchErrorDetails</a></code>
- <code><a href="./src/resources/organization/workspaces/workspaces.ts">UserProfileClearedErrorDetails</a></code>
- <code><a href="./src/resources/organization/workspaces/workspaces.ts">Workspace</a></code>
- <code><a href="./src/resources/organization/workspaces/workspaces.ts">WorkspaceCreatedIncompleteErrorDetails</a></code>
- <code><a href="./src/resources/organization/workspaces/workspaces.ts">WorkspaceMember</a></code>
- <code><a href="./src/resources/organization/workspaces/workspaces.ts">WorkspaceMemberLimitExceededErrorDetails</a></code>
- <code><a href="./src/resources/organization/workspaces/workspaces.ts">WorkspacePolicyField</a></code>
- <code><a href="./src/resources/organization/workspaces/workspaces.ts">WorkspacePolicyViolationErrorDetails</a></code>
- <code><a href="./src/resources/organization/workspaces/workspaces.ts">WorkspaceRole</a></code>
- <code><a href="./src/resources/organization/workspaces/workspaces.ts">BAAConfirmationRequiredError</a></code>
- <code><a href="./src/resources/organization/workspaces/workspaces.ts">KeyProfileMismatchError</a></code>
- <code><a href="./src/resources/organization/workspaces/workspaces.ts">StorageProfileMismatchError</a></code>
- <code><a href="./src/resources/organization/workspaces/workspaces.ts">UserProfileClearedError</a></code>
- <code><a href="./src/resources/organization/workspaces/workspaces.ts">WorkspaceMemberLimitExceededError</a></code>
- <code><a href="./src/resources/organization/workspaces/workspaces.ts">WorkspacePolicyViolationError</a></code>
- <code><a href="./src/resources/organization/workspaces/workspaces.ts">StorageAttachedDuringArchiveError</a></code>
- <code><a href="./src/resources/organization/workspaces/workspaces.ts">WorkspaceCreatedIncompleteError</a></code>

Methods:

- <code title="post /v1/organizations/workspaces">client.organization.workspaces.<a href="./src/resources/organization/workspaces/workspaces.ts">create</a>({ ...params }) -> Workspace</code>
- <code title="get /v1/organizations/workspaces/{workspace_id}">client.organization.workspaces.<a href="./src/resources/organization/workspaces/workspaces.ts">retrieve</a>(workspaceID) -> Workspace</code>
- <code title="post /v1/organizations/workspaces/{workspace_id}">client.organization.workspaces.<a href="./src/resources/organization/workspaces/workspaces.ts">update</a>(workspaceID, { ...params }) -> Workspace</code>
- <code title="get /v1/organizations/workspaces">client.organization.workspaces.<a href="./src/resources/organization/workspaces/workspaces.ts">list</a>({ ...params }) -> WorkspacesPage</code>
- <code title="post /v1/organizations/workspaces/{workspace_id}/archive">client.organization.workspaces.<a href="./src/resources/organization/workspaces/workspaces.ts">archive</a>(workspaceID) -> Workspace</code>

### RateLimits

Types:

- <code><a href="./src/resources/organization/workspaces/rate-limits.ts">WorkspaceRateLimit</a></code>
- <code><a href="./src/resources/organization/workspaces/rate-limits.ts">WorkspaceRateLimitOrganizationSource</a></code>
- <code><a href="./src/resources/organization/workspaces/rate-limits.ts">WorkspaceRateLimitType</a></code>
- <code><a href="./src/resources/organization/workspaces/rate-limits.ts">WorkspaceRateLimitUpdateValue</a></code>
- <code><a href="./src/resources/organization/workspaces/rate-limits.ts">WorkspaceRateLimitValue</a></code>
- <code><a href="./src/resources/organization/workspaces/rate-limits.ts">WorkspaceRateLimitWorkspaceSource</a></code>

Methods:

- <code title="post /v1/organizations/workspaces/{workspace_id}/rate_limits/{rate_limit_id}">client.organization.workspaces.rateLimits.<a href="./src/resources/organization/workspaces/rate-limits.ts">update</a>(rateLimitID, { ...params }) -> WorkspaceRateLimit</code>
- <code title="get /v1/organizations/workspaces/{workspace_id}/rate_limits">client.organization.workspaces.rateLimits.<a href="./src/resources/organization/workspaces/rate-limits.ts">list</a>(workspaceID, { ...params }) -> WorkspaceRateLimitsPageCursor</code>

### Members

Types:

- <code><a href="./src/resources/organization/workspaces/members.ts">MemberRemoveResponse</a></code>

Methods:

- <code title="get /v1/organizations/workspaces/{workspace_id}/members/{user_id}">client.organization.workspaces.members.<a href="./src/resources/organization/workspaces/members.ts">retrieve</a>(userID, { ...params }) -> WorkspaceMember</code>
- <code title="post /v1/organizations/workspaces/{workspace_id}/members/{user_id}">client.organization.workspaces.members.<a href="./src/resources/organization/workspaces/members.ts">update</a>(userID, { ...params }) -> WorkspaceMember</code>
- <code title="get /v1/organizations/workspaces/{workspace_id}/members">client.organization.workspaces.members.<a href="./src/resources/organization/workspaces/members.ts">list</a>(workspaceID, { ...params }) -> WorkspaceMembersPage</code>
- <code title="post /v1/organizations/workspaces/{workspace_id}/members">client.organization.workspaces.members.<a href="./src/resources/organization/workspaces/members.ts">add</a>(workspaceID, { ...params }) -> WorkspaceMember</code>
- <code title="delete /v1/organizations/workspaces/{workspace_id}/members/{user_id}">client.organization.workspaces.members.<a href="./src/resources/organization/workspaces/members.ts">remove</a>(userID, { ...params }) -> MemberRemoveResponse</code>

### ServiceAccounts

Types:

- <code><a href="./src/resources/organization/workspaces/service-accounts.ts">ServiceAccountRemoveResponse</a></code>

Methods:

- <code title="get /v1/organizations/workspaces/{workspace_id}/service_accounts/{service_account_id}">client.organization.workspaces.serviceAccounts.<a href="./src/resources/organization/workspaces/service-accounts.ts">retrieve</a>(serviceAccountID, { ...params }) -> ServiceAccountWorkspaceMember</code>
- <code title="post /v1/organizations/workspaces/{workspace_id}/service_accounts/{service_account_id}">client.organization.workspaces.serviceAccounts.<a href="./src/resources/organization/workspaces/service-accounts.ts">update</a>(serviceAccountID, { ...params }) -> ServiceAccountWorkspaceMember</code>
- <code title="get /v1/organizations/workspaces/{workspace_id}/service_accounts">client.organization.workspaces.serviceAccounts.<a href="./src/resources/organization/workspaces/service-accounts.ts">list</a>(workspaceID, { ...params }) -> ServiceAccountWorkspaceMembersPageCursor</code>
- <code title="post /v1/organizations/workspaces/{workspace_id}/service_accounts">client.organization.workspaces.serviceAccounts.<a href="./src/resources/organization/workspaces/service-accounts.ts">add</a>(workspaceID, { ...params }) -> ServiceAccountWorkspaceMember</code>
- <code title="delete /v1/organizations/workspaces/{workspace_id}/service_accounts/{service_account_id}">client.organization.workspaces.serviceAccounts.<a href="./src/resources/organization/workspaces/service-accounts.ts">remove</a>(serviceAccountID, { ...params }) -> ServiceAccountRemoveResponse</code>

## RateLimits

Types:

- <code><a href="./src/resources/organization/rate-limits.ts">OrganizationRateLimit</a></code>
- <code><a href="./src/resources/organization/rate-limits.ts">OrganizationRateLimitBatchGroup</a></code>
- <code><a href="./src/resources/organization/rate-limits.ts">OrganizationRateLimitFilesGroup</a></code>
- <code><a href="./src/resources/organization/rate-limits.ts">OrganizationRateLimitModelGroup</a></code>
- <code><a href="./src/resources/organization/rate-limits.ts">OrganizationRateLimitSkillsGroup</a></code>
- <code><a href="./src/resources/organization/rate-limits.ts">OrganizationRateLimitTokenCountGroup</a></code>
- <code><a href="./src/resources/organization/rate-limits.ts">OrganizationRateLimitValue</a></code>
- <code><a href="./src/resources/organization/rate-limits.ts">OrganizationRateLimitWebSearchGroup</a></code>

Methods:

- <code title="get /v1/organizations/rate_limits">client.organization.rateLimits.<a href="./src/resources/organization/rate-limits.ts">list</a>({ ...params }) -> OrganizationRateLimitsPageCursor</code>

## ComplianceSettings

Types:

- <code><a href="./src/resources/organization/compliance-settings.ts">ComplianceAPIInUseErrorDetails</a></code>
- <code><a href="./src/resources/organization/compliance-settings.ts">ComplianceSettingsState</a></code>
- <code><a href="./src/resources/organization/compliance-settings.ts">ComplianceSettingsStateDisabled</a></code>
- <code><a href="./src/resources/organization/compliance-settings.ts">ComplianceSettingsStateDisabledParam</a></code>
- <code><a href="./src/resources/organization/compliance-settings.ts">ComplianceSettingsStateEnabled</a></code>
- <code><a href="./src/resources/organization/compliance-settings.ts">ComplianceSettingsStateEnabledParam</a></code>
- <code><a href="./src/resources/organization/compliance-settings.ts">ComplianceSettingsStateParam</a></code>
- <code><a href="./src/resources/organization/compliance-settings.ts">OrganizationComplianceSettings</a></code>
- <code><a href="./src/resources/organization/compliance-settings.ts">ComplianceAPIInUseError</a></code>

Methods:

- <code title="get /v1/organizations/compliance_settings">client.organization.complianceSettings.<a href="./src/resources/organization/compliance-settings.ts">retrieve</a>() -> OrganizationComplianceSettings</code>
- <code title="post /v1/organizations/compliance_settings">client.organization.complianceSettings.<a href="./src/resources/organization/compliance-settings.ts">update</a>({ ...params }) -> OrganizationComplianceSettings</code>

## Analytics

Types:

- <code><a href="./src/resources/organization/analytics/analytics.ts">AnalyticsArtifactActivity</a></code>
- <code><a href="./src/resources/organization/analytics/analytics.ts">AnalyticsArtifactGroupBy</a></code>
- <code><a href="./src/resources/organization/analytics/analytics.ts">AnalyticsChatCoworkUnifiedChatMetrics</a></code>
- <code><a href="./src/resources/organization/analytics/analytics.ts">AnalyticsChatCoworkUnifiedMetrics</a></code>
- <code><a href="./src/resources/organization/analytics/analytics.ts">AnalyticsChatCoworkUnifiedSessionsMetrics</a></code>
- <code><a href="./src/resources/organization/analytics/analytics.ts">AnalyticsChatMetrics</a></code>
- <code><a href="./src/resources/organization/analytics/analytics.ts">AnalyticsClaudeCodeMetrics</a></code>
- <code><a href="./src/resources/organization/analytics/analytics.ts">AnalyticsClaudeTagMetrics</a></code>
- <code><a href="./src/resources/organization/analytics/analytics.ts">AnalyticsConnectorActivity</a></code>
- <code><a href="./src/resources/organization/analytics/analytics.ts">AnalyticsConnectorChatCoworkUnifiedChatMetrics</a></code>
- <code><a href="./src/resources/organization/analytics/analytics.ts">AnalyticsConnectorChatCoworkUnifiedMetrics</a></code>
- <code><a href="./src/resources/organization/analytics/analytics.ts">AnalyticsConnectorChatCoworkUnifiedSessionsMetrics</a></code>
- <code><a href="./src/resources/organization/analytics/analytics.ts">AnalyticsConnectorChatMetrics</a></code>
- <code><a href="./src/resources/organization/analytics/analytics.ts">AnalyticsConnectorClaudeCodeMetrics</a></code>
- <code><a href="./src/resources/organization/analytics/analytics.ts">AnalyticsConnectorCoworkMetrics</a></code>
- <code><a href="./src/resources/organization/analytics/analytics.ts">AnalyticsConnectorGroupBy</a></code>
- <code><a href="./src/resources/organization/analytics/analytics.ts">AnalyticsConnectorOfficeMetrics</a></code>
- <code><a href="./src/resources/organization/analytics/analytics.ts">AnalyticsConnectorOfficeProductMetrics</a></code>
- <code><a href="./src/resources/organization/analytics/analytics.ts">AnalyticsCoreCodeMetrics</a></code>
- <code><a href="./src/resources/organization/analytics/analytics.ts">AnalyticsCoworkMetrics</a></code>
- <code><a href="./src/resources/organization/analytics/analytics.ts">AnalyticsDesignMetrics</a></code>
- <code><a href="./src/resources/organization/analytics/analytics.ts">AnalyticsLinesOfCode</a></code>
- <code><a href="./src/resources/organization/analytics/analytics.ts">AnalyticsOfficeMetrics</a></code>
- <code><a href="./src/resources/organization/analytics/analytics.ts">AnalyticsOfficeProductMetrics</a></code>
- <code><a href="./src/resources/organization/analytics/analytics.ts">AnalyticsOrder</a></code>
- <code><a href="./src/resources/organization/analytics/analytics.ts">AnalyticsPluginActivity</a></code>
- <code><a href="./src/resources/organization/analytics/analytics.ts">AnalyticsPluginChatCoworkUnifiedMetrics</a></code>
- <code><a href="./src/resources/organization/analytics/analytics.ts">AnalyticsPluginClaudeCodeMetrics</a></code>
- <code><a href="./src/resources/organization/analytics/analytics.ts">AnalyticsPluginCoworkMetrics</a></code>
- <code><a href="./src/resources/organization/analytics/analytics.ts">AnalyticsPluginGroupBy</a></code>
- <code><a href="./src/resources/organization/analytics/analytics.ts">AnalyticsProjectActivity</a></code>
- <code><a href="./src/resources/organization/analytics/analytics.ts">AnalyticsProjectGroupBy</a></code>
- <code><a href="./src/resources/organization/analytics/analytics.ts">AnalyticsScienceMetrics</a></code>
- <code><a href="./src/resources/organization/analytics/analytics.ts">AnalyticsSingleDayActivitySummary</a></code>
- <code><a href="./src/resources/organization/analytics/analytics.ts">AnalyticsSkillActivity</a></code>
- <code><a href="./src/resources/organization/analytics/analytics.ts">AnalyticsSkillChatCoworkUnifiedChatMetrics</a></code>
- <code><a href="./src/resources/organization/analytics/analytics.ts">AnalyticsSkillChatCoworkUnifiedMetrics</a></code>
- <code><a href="./src/resources/organization/analytics/analytics.ts">AnalyticsSkillChatCoworkUnifiedSessionsMetrics</a></code>
- <code><a href="./src/resources/organization/analytics/analytics.ts">AnalyticsSkillChatMetrics</a></code>
- <code><a href="./src/resources/organization/analytics/analytics.ts">AnalyticsSkillClaudeCodeMetrics</a></code>
- <code><a href="./src/resources/organization/analytics/analytics.ts">AnalyticsSkillCoworkMetrics</a></code>
- <code><a href="./src/resources/organization/analytics/analytics.ts">AnalyticsSkillGroupBy</a></code>
- <code><a href="./src/resources/organization/analytics/analytics.ts">AnalyticsSkillOfficeMetrics</a></code>
- <code><a href="./src/resources/organization/analytics/analytics.ts">AnalyticsSkillOfficeProductMetrics</a></code>
- <code><a href="./src/resources/organization/analytics/analytics.ts">AnalyticsToolActionCounts</a></code>
- <code><a href="./src/resources/organization/analytics/analytics.ts">AnalyticsToolActions</a></code>
- <code><a href="./src/resources/organization/analytics/analytics.ts">AnalyticsUser</a></code>
- <code><a href="./src/resources/organization/analytics/analytics.ts">AnalyticsUserActivity</a></code>
- <code><a href="./src/resources/organization/analytics/analytics.ts">AnalyticsUserGroupBy</a></code>

### Summaries

Methods:

- <code title="get /v1/organizations/analytics/summaries">client.organization.analytics.summaries.<a href="./src/resources/organization/analytics/summaries.ts">list</a>({ ...params }) -> AnalyticsSingleDayActivitySummariesPageCursor</code>

### Users

Methods:

- <code title="get /v1/organizations/analytics/users">client.organization.analytics.users.<a href="./src/resources/organization/analytics/users.ts">list</a>({ ...params }) -> AnalyticsUserActivitiesPageCursor</code>

### Apps

#### Chat

##### Projects

Methods:

- <code title="get /v1/organizations/analytics/apps/chat/projects">client.organization.analytics.apps.chat.projects.<a href="./src/resources/organization/analytics/apps/chat/projects.ts">list</a>({ ...params }) -> AnalyticsProjectActivitiesPageCursor</code>

### Connectors

Methods:

- <code title="get /v1/organizations/analytics/connectors">client.organization.analytics.connectors.<a href="./src/resources/organization/analytics/connectors.ts">list</a>({ ...params }) -> AnalyticsConnectorActivitiesPageCursor</code>

### Plugins

Methods:

- <code title="get /v1/organizations/analytics/plugins">client.organization.analytics.plugins.<a href="./src/resources/organization/analytics/plugins.ts">list</a>({ ...params }) -> AnalyticsPluginActivitiesPageCursor</code>

### Skills

Methods:

- <code title="get /v1/organizations/analytics/skills">client.organization.analytics.skills.<a href="./src/resources/organization/analytics/skills.ts">list</a>({ ...params }) -> AnalyticsSkillActivitiesPageCursor</code>

### Artifacts

Methods:

- <code title="get /v1/organizations/analytics/artifacts">client.organization.analytics.artifacts.<a href="./src/resources/organization/analytics/artifacts.ts">list</a>({ ...params }) -> AnalyticsArtifactActivitiesPageCursor</code>

## SpendLimits

Types:

- <code><a href="./src/resources/organization/spend-limits/spend-limits.ts">SpendLimit</a></code>
- <code><a href="./src/resources/organization/spend-limits/spend-limits.ts">SpendLimitAutoRaise</a></code>
- <code><a href="./src/resources/organization/spend-limits/spend-limits.ts">SpendLimitAutoRaiseRevertsTo</a></code>
- <code><a href="./src/resources/organization/spend-limits/spend-limits.ts">SpendLimitAutoRaiseRevertsToAmount</a></code>
- <code><a href="./src/resources/organization/spend-limits/spend-limits.ts">SpendLimitAutoRaiseRevertsToInherited</a></code>
- <code><a href="./src/resources/organization/spend-limits/spend-limits.ts">SpendLimitOrganizationScope</a></code>
- <code><a href="./src/resources/organization/spend-limits/spend-limits.ts">SpendLimitOrganizationServiceScope</a></code>
- <code><a href="./src/resources/organization/spend-limits/spend-limits.ts">SpendLimitPeriod</a></code>
- <code><a href="./src/resources/organization/spend-limits/spend-limits.ts">SpendLimitRBACGroupScope</a></code>
- <code><a href="./src/resources/organization/spend-limits/spend-limits.ts">SpendLimitScopedAPIKeyActor</a></code>
- <code><a href="./src/resources/organization/spend-limits/spend-limits.ts">SpendLimitSeatTierScope</a></code>
- <code><a href="./src/resources/organization/spend-limits/spend-limits.ts">SpendLimitUsageTierScope</a></code>
- <code><a href="./src/resources/organization/spend-limits/spend-limits.ts">SpendLimitUserActor</a></code>
- <code><a href="./src/resources/organization/spend-limits/spend-limits.ts">SpendLimitUserScope</a></code>
- <code><a href="./src/resources/organization/spend-limits/spend-limits.ts">SpendLimitWorkspaceScope</a></code>
- <code><a href="./src/resources/organization/spend-limits/spend-limits.ts">SpendSummary</a></code>

### Effective

Methods:

- <code title="get /v1/organizations/spend_limits/effective">client.organization.spendLimits.effective.<a href="./src/resources/organization/spend-limits/effective.ts">list</a>({ ...params }) -> SpendSummariesPageCursor</code>

### IncreaseRequests

Types:

- <code><a href="./src/resources/organization/spend-limits/increase-requests.ts">SpendLimitIncreaseRequest</a></code>
- <code><a href="./src/resources/organization/spend-limits/increase-requests.ts">SpendLimitIncreaseRequestActor</a></code>
- <code><a href="./src/resources/organization/spend-limits/increase-requests.ts">SpendLimitIncreaseRequestAutoApprovalResolution</a></code>
- <code><a href="./src/resources/organization/spend-limits/increase-requests.ts">SpendLimitIncreaseRequestDecisionResolution</a></code>
- <code><a href="./src/resources/organization/spend-limits/increase-requests.ts">SpendLimitIncreaseRequestResolution</a></code>
- <code><a href="./src/resources/organization/spend-limits/increase-requests.ts">SpendLimitIncreaseRequestResolvedBy</a></code>
- <code><a href="./src/resources/organization/spend-limits/increase-requests.ts">SpendLimitIncreaseRequestStatus</a></code>
- <code><a href="./src/resources/organization/spend-limits/increase-requests.ts">IncreaseRequestApproveResponse</a></code>

Methods:

- <code title="get /v1/organizations/spend_limit_increase_requests/{spend_limit_increase_request_id}">client.organization.spendLimits.increaseRequests.<a href="./src/resources/organization/spend-limits/increase-requests.ts">retrieve</a>(spendLimitIncreaseRequestID) -> SpendLimitIncreaseRequest</code>
- <code title="get /v1/organizations/spend_limit_increase_requests">client.organization.spendLimits.increaseRequests.<a href="./src/resources/organization/spend-limits/increase-requests.ts">list</a>({ ...params }) -> SpendLimitIncreaseRequestsPageCursor</code>
- <code title="post /v1/organizations/spend_limit_increase_requests/{spend_limit_increase_request_id}/approve">client.organization.spendLimits.increaseRequests.<a href="./src/resources/organization/spend-limits/increase-requests.ts">approve</a>(spendLimitIncreaseRequestID, { ...params }) -> IncreaseRequestApproveResponse</code>
- <code title="post /v1/organizations/spend_limit_increase_requests/{spend_limit_increase_request_id}/deny">client.organization.spendLimits.increaseRequests.<a href="./src/resources/organization/spend-limits/increase-requests.ts">deny</a>(spendLimitIncreaseRequestID, { ...params }) -> SpendLimitIncreaseRequest</code>

## RBACGroups

Types:

- <code><a href="./src/resources/organization/rbac-groups/rbac-groups.ts">DeletedRBACGroup</a></code>
- <code><a href="./src/resources/organization/rbac-groups/rbac-groups.ts">RBACGroup</a></code>
- <code><a href="./src/resources/organization/rbac-groups/rbac-groups.ts">RBACGroupGrantsOwnerAccessErrorDetails</a></code>
- <code><a href="./src/resources/organization/rbac-groups/rbac-groups.ts">RBACGroupOwnerAccessUnconfirmedErrorDetails</a></code>
- <code><a href="./src/resources/organization/rbac-groups/rbac-groups.ts">RBACGroupGrantsOwnerAccessError</a></code>
- <code><a href="./src/resources/organization/rbac-groups/rbac-groups.ts">RBACGroupOwnerAccessUnconfirmedError</a></code>

Methods:

- <code title="post /v1/organizations/rbac_groups">client.organization.rbacGroups.<a href="./src/resources/organization/rbac-groups/rbac-groups.ts">create</a>({ ...params }) -> RBACGroup</code>
- <code title="get /v1/organizations/rbac_groups/{rbac_group_id}">client.organization.rbacGroups.<a href="./src/resources/organization/rbac-groups/rbac-groups.ts">retrieve</a>(rbacGroupID) -> RBACGroup</code>
- <code title="post /v1/organizations/rbac_groups/{rbac_group_id}">client.organization.rbacGroups.<a href="./src/resources/organization/rbac-groups/rbac-groups.ts">update</a>(rbacGroupID, { ...params }) -> RBACGroup</code>
- <code title="get /v1/organizations/rbac_groups">client.organization.rbacGroups.<a href="./src/resources/organization/rbac-groups/rbac-groups.ts">list</a>({ ...params }) -> RBACGroupsPageCursor</code>
- <code title="delete /v1/organizations/rbac_groups/{rbac_group_id}">client.organization.rbacGroups.<a href="./src/resources/organization/rbac-groups/rbac-groups.ts">delete</a>(rbacGroupID) -> DeletedRBACGroup</code>

### Members

Types:

- <code><a href="./src/resources/organization/rbac-groups/members.ts">DeletedRBACGroupMember</a></code>
- <code><a href="./src/resources/organization/rbac-groups/members.ts">RBACGroupMember</a></code>

Methods:

- <code title="get /v1/organizations/rbac_groups/{rbac_group_id}/members">client.organization.rbacGroups.members.<a href="./src/resources/organization/rbac-groups/members.ts">list</a>(rbacGroupID, { ...params }) -> RBACGroupMembersPageCursor</code>
- <code title="post /v1/organizations/rbac_groups/{rbac_group_id}/members">client.organization.rbacGroups.members.<a href="./src/resources/organization/rbac-groups/members.ts">add</a>(rbacGroupID, { ...params }) -> RBACGroupMember</code>
- <code title="delete /v1/organizations/rbac_groups/{rbac_group_id}/members/{user_id}">client.organization.rbacGroups.members.<a href="./src/resources/organization/rbac-groups/members.ts">remove</a>(userID, { ...params }) -> DeletedRBACGroupMember</code>

## RBACRoles

Types:

- <code><a href="./src/resources/organization/rbac-roles/rbac-roles.ts">RBACRole</a></code>
- <code><a href="./src/resources/organization/rbac-roles/rbac-roles.ts">RBACRoleSource</a></code>
- <code><a href="./src/resources/organization/rbac-roles/rbac-roles.ts">RBACRoleSourceBuiltIn</a></code>
- <code><a href="./src/resources/organization/rbac-roles/rbac-roles.ts">RBACRoleSourceCustom</a></code>

Methods:

- <code title="get /v1/organizations/rbac_roles/{rbac_role_id}">client.organization.rbacRoles.<a href="./src/resources/organization/rbac-roles/rbac-roles.ts">retrieve</a>(rbacRoleID) -> RBACRole</code>
- <code title="get /v1/organizations/rbac_roles">client.organization.rbacRoles.<a href="./src/resources/organization/rbac-roles/rbac-roles.ts">list</a>({ ...params }) -> RBACRolesPageCursor</code>

### Permissions

Types:

- <code><a href="./src/resources/organization/rbac-roles/permissions.ts">RBACAllConnectorsPermissionResource</a></code>
- <code><a href="./src/resources/organization/rbac-roles/permissions.ts">RBACConnectorPermissionResource</a></code>
- <code><a href="./src/resources/organization/rbac-roles/permissions.ts">RBACConnectorScopePermissionResource</a></code>
- <code><a href="./src/resources/organization/rbac-roles/permissions.ts">RBACConnectorToolPermissionResource</a></code>
- <code><a href="./src/resources/organization/rbac-roles/permissions.ts">RBACOrganizationPermissionResource</a></code>
- <code><a href="./src/resources/organization/rbac-roles/permissions.ts">RBACRolePermission</a></code>

Methods:

- <code title="get /v1/organizations/rbac_roles/{rbac_role_id}/permissions">client.organization.rbacRoles.permissions.<a href="./src/resources/organization/rbac-roles/permissions.ts">list</a>(rbacRoleID, { ...params }) -> RBACRolePermissionsPageCursor</code>

## Plugins

Types:

- <code><a href="./src/resources/organization/plugins/plugins.ts">DeletedPlugin</a></code>
- <code><a href="./src/resources/organization/plugins/plugins.ts">Plugin</a></code>
- <code><a href="./src/resources/organization/plugins/plugins.ts">PluginActor</a></code>
- <code><a href="./src/resources/organization/plugins/plugins.ts">PluginAPIActor</a></code>
- <code><a href="./src/resources/organization/plugins/plugins.ts">PluginComponent</a></code>
- <code><a href="./src/resources/organization/plugins/plugins.ts">PluginContentScan</a></code>
- <code><a href="./src/resources/organization/plugins/plugins.ts">PluginInstallationPreference</a></code>
- <code><a href="./src/resources/organization/plugins/plugins.ts">PluginInstallationTarget</a></code>
- <code><a href="./src/resources/organization/plugins/plugins.ts">PluginNameTakenErrorDetails</a></code>
- <code><a href="./src/resources/organization/plugins/plugins.ts">PluginOwner</a></code>
- <code><a href="./src/resources/organization/plugins/plugins.ts">PluginOwnerOrganization</a></code>
- <code><a href="./src/resources/organization/plugins/plugins.ts">PluginOwnerType</a></code>
- <code><a href="./src/resources/organization/plugins/plugins.ts">PluginOwnerUser</a></code>
- <code><a href="./src/resources/organization/plugins/plugins.ts">PluginReach</a></code>
- <code><a href="./src/resources/organization/plugins/plugins.ts">PluginShareTarget</a></code>
- <code><a href="./src/resources/organization/plugins/plugins.ts">PluginTargetOrganization</a></code>
- <code><a href="./src/resources/organization/plugins/plugins.ts">PluginTargetOrganizationMember</a></code>
- <code><a href="./src/resources/organization/plugins/plugins.ts">PluginTargetRBACGroup</a></code>
- <code><a href="./src/resources/organization/plugins/plugins.ts">PluginUserActor</a></code>
- <code><a href="./src/resources/organization/plugins/plugins.ts">RegistrationPendingErrorDetails</a></code>
- <code><a href="./src/resources/organization/plugins/plugins.ts">ScanFailedErrorDetails</a></code>
- <code><a href="./src/resources/organization/plugins/plugins.ts">ScanPendingErrorDetails</a></code>
- <code><a href="./src/resources/organization/plugins/plugins.ts">ScanFailedError</a></code>
- <code><a href="./src/resources/organization/plugins/plugins.ts">PluginNameTakenError</a></code>
- <code><a href="./src/resources/organization/plugins/plugins.ts">ScanPendingError</a></code>
- <code><a href="./src/resources/organization/plugins/plugins.ts">RegistrationPendingError</a></code>

Methods:

- <code title="post /v1/organizations/plugins">client.organization.plugins.<a href="./src/resources/organization/plugins/plugins.ts">create</a>({ ...params }) -> Plugin</code>
- <code title="get /v1/organizations/plugins/{plugin_id}">client.organization.plugins.<a href="./src/resources/organization/plugins/plugins.ts">retrieve</a>(pluginID, { ...params }) -> Plugin</code>
- <code title="post /v1/organizations/plugins/{plugin_id}">client.organization.plugins.<a href="./src/resources/organization/plugins/plugins.ts">update</a>(pluginID, { ...params }) -> Plugin</code>
- <code title="get /v1/organizations/plugins">client.organization.plugins.<a href="./src/resources/organization/plugins/plugins.ts">list</a>({ ...params }) -> PluginsPageCursor</code>
- <code title="delete /v1/organizations/plugins/{plugin_id}">client.organization.plugins.<a href="./src/resources/organization/plugins/plugins.ts">delete</a>(pluginID) -> DeletedPlugin</code>

### Versions

Types:

- <code><a href="./src/resources/organization/plugins/versions.ts">PluginVersion</a></code>

Methods:

- <code title="post /v1/organizations/plugins/{plugin_id}/versions">client.organization.plugins.versions.<a href="./src/resources/organization/plugins/versions.ts">create</a>(pluginID, { ...params }) -> PluginVersion</code>
- <code title="get /v1/organizations/plugins/{plugin_id}/versions/{version}">client.organization.plugins.versions.<a href="./src/resources/organization/plugins/versions.ts">retrieve</a>(version, { ...params }) -> PluginVersion</code>
- <code title="get /v1/organizations/plugins/{plugin_id}/versions">client.organization.plugins.versions.<a href="./src/resources/organization/plugins/versions.ts">list</a>(pluginID, { ...params }) -> PluginVersionsPageCursor</code>
- <code title="get /v1/organizations/plugins/{plugin_id}/versions/{version}/content">client.organization.plugins.versions.<a href="./src/resources/organization/plugins/versions.ts">download</a>(version, { ...params }) -> Response</code>

### InstallationSettings

Types:

- <code><a href="./src/resources/organization/plugins/installation-settings.ts">DeletedPluginInstallationSetting</a></code>
- <code><a href="./src/resources/organization/plugins/installation-settings.ts">PluginInstallationSetting</a></code>

Methods:

- <code title="post /v1/organizations/plugins/{plugin_id}/installation_settings/{target}">client.organization.plugins.installationSettings.<a href="./src/resources/organization/plugins/installation-settings.ts">update</a>(target, { ...params }) -> PluginInstallationSetting</code>
- <code title="get /v1/organizations/plugins/{plugin_id}/installation_settings">client.organization.plugins.installationSettings.<a href="./src/resources/organization/plugins/installation-settings.ts">list</a>(pluginID, { ...params }) -> PluginInstallationSettingsPageCursor</code>
- <code title="delete /v1/organizations/plugins/{plugin_id}/installation_settings/{target}">client.organization.plugins.installationSettings.<a href="./src/resources/organization/plugins/installation-settings.ts">remove</a>(target, { ...params }) -> DeletedPluginInstallationSetting</code>

### Shares

Types:

- <code><a href="./src/resources/organization/plugins/shares.ts">PluginShare</a></code>

Methods:

- <code title="get /v1/organizations/plugins/{plugin_id}/shares">client.organization.plugins.shares.<a href="./src/resources/organization/plugins/shares.ts">list</a>(pluginID, { ...params }) -> PluginSharesPageCursor</code>

## PluginMarketplaces

Types:

- <code><a href="./src/resources/organization/plugin-marketplaces.ts">PluginMarketplace</a></code>
- <code><a href="./src/resources/organization/plugin-marketplaces.ts">PluginMarketplaceSource</a></code>
- <code><a href="./src/resources/organization/plugin-marketplaces.ts">PluginMarketplaceValidationPluginErrorObject</a></code>
- <code><a href="./src/resources/organization/plugin-marketplaces.ts">PluginMarketplaceValidationPluginWarning</a></code>
- <code><a href="./src/resources/organization/plugin-marketplaces.ts">PluginMarketplaceValidationPluginWarnings</a></code>
- <code><a href="./src/resources/organization/plugin-marketplaces.ts">PluginMarketplaceValidationReport</a></code>

Methods:

- <code title="get /v1/organizations/plugin_marketplaces/{marketplace_id}">client.organization.pluginMarketplaces.<a href="./src/resources/organization/plugin-marketplaces.ts">retrieve</a>(marketplaceID, { ...params }) -> PluginMarketplace</code>
- <code title="post /v1/organizations/plugin_marketplaces/{marketplace_id}">client.organization.pluginMarketplaces.<a href="./src/resources/organization/plugin-marketplaces.ts">update</a>(marketplaceID, { ...params }) -> PluginMarketplace</code>
- <code title="get /v1/organizations/plugin_marketplaces">client.organization.pluginMarketplaces.<a href="./src/resources/organization/plugin-marketplaces.ts">list</a>({ ...params }) -> PluginMarketplacesPageCursor</code>
- <code title="post /v1/organizations/plugin_marketplaces/validate_archive">client.organization.pluginMarketplaces.<a href="./src/resources/organization/plugin-marketplaces.ts">validateArchive</a>({ ...params }) -> PluginMarketplaceValidationReport</code>
- <code title="post /v1/organizations/plugin_marketplaces/validate_repository">client.organization.pluginMarketplaces.<a href="./src/resources/organization/plugin-marketplaces.ts">validateRepository</a>({ ...params }) -> PluginMarketplaceValidationReport</code>

## TelemetryDestinations

Types:

- <code><a href="./src/resources/organization/telemetry-destinations/telemetry-destinations.ts">DeletedTelemetryDestination</a></code>
- <code><a href="./src/resources/organization/telemetry-destinations/telemetry-destinations.ts">TelemetryDestination</a></code>
- <code><a href="./src/resources/organization/telemetry-destinations/telemetry-destinations.ts">TelemetryDestinationContentMode</a></code>
- <code><a href="./src/resources/organization/telemetry-destinations/telemetry-destinations.ts">TelemetryDestinationDeliveryHealth</a></code>
- <code><a href="./src/resources/organization/telemetry-destinations/telemetry-destinations.ts">TelemetryDestinationDisabledReason</a></code>
- <code><a href="./src/resources/organization/telemetry-destinations/telemetry-destinations.ts">TelemetryDestinationDisabledReasonCaller</a></code>
- <code><a href="./src/resources/organization/telemetry-destinations/telemetry-destinations.ts">TelemetryDestinationDisabledReasonInvalidAddress</a></code>
- <code><a href="./src/resources/organization/telemetry-destinations/telemetry-destinations.ts">TelemetryDestinationDisabledReasonRedirect</a></code>
- <code><a href="./src/resources/organization/telemetry-destinations/telemetry-destinations.ts">TelemetryDestinationDisabledReasonSustainedFailure</a></code>
- <code><a href="./src/resources/organization/telemetry-destinations/telemetry-destinations.ts">TelemetryDestinationSignalDeliveryHealth</a></code>
- <code><a href="./src/resources/organization/telemetry-destinations/telemetry-destinations.ts">TelemetryDestinationState</a></code>
- <code><a href="./src/resources/organization/telemetry-destinations/telemetry-destinations.ts">TelemetryDestinationStateDisabled</a></code>
- <code><a href="./src/resources/organization/telemetry-destinations/telemetry-destinations.ts">TelemetryDestinationStateDisabledParams</a></code>
- <code><a href="./src/resources/organization/telemetry-destinations/telemetry-destinations.ts">TelemetryDestinationStateEnabled</a></code>
- <code><a href="./src/resources/organization/telemetry-destinations/telemetry-destinations.ts">TelemetryDestinationStateEnabledParams</a></code>
- <code><a href="./src/resources/organization/telemetry-destinations/telemetry-destinations.ts">TelemetryDestinationStateParams</a></code>
- <code><a href="./src/resources/organization/telemetry-destinations/telemetry-destinations.ts">TelemetryDestinationTestFailure</a></code>
- <code><a href="./src/resources/organization/telemetry-destinations/telemetry-destinations.ts">TelemetryDestinationTestResponse</a></code>
- <code><a href="./src/resources/organization/telemetry-destinations/telemetry-destinations.ts">TelemetryDestinationTestResult</a></code>
- <code><a href="./src/resources/organization/telemetry-destinations/telemetry-destinations.ts">TelemetryDestinationTestSuccess</a></code>
- <code><a href="./src/resources/organization/telemetry-destinations/telemetry-destinations.ts">TelemetryDestinationTraces</a></code>
- <code><a href="./src/resources/organization/telemetry-destinations/telemetry-destinations.ts">TelemetryDestinationTracesParams</a></code>
- <code><a href="./src/resources/organization/telemetry-destinations/telemetry-destinations.ts">TelemetryDestinationWorkspaces</a></code>
- <code><a href="./src/resources/organization/telemetry-destinations/telemetry-destinations.ts">TelemetryDestinationWorkspacesAll</a></code>
- <code><a href="./src/resources/organization/telemetry-destinations/telemetry-destinations.ts">TelemetryDestinationWorkspacesAllParams</a></code>
- <code><a href="./src/resources/organization/telemetry-destinations/telemetry-destinations.ts">TelemetryDestinationWorkspacesExclude</a></code>
- <code><a href="./src/resources/organization/telemetry-destinations/telemetry-destinations.ts">TelemetryDestinationWorkspacesExcludeParams</a></code>
- <code><a href="./src/resources/organization/telemetry-destinations/telemetry-destinations.ts">TelemetryDestinationWorkspacesInclude</a></code>
- <code><a href="./src/resources/organization/telemetry-destinations/telemetry-destinations.ts">TelemetryDestinationWorkspacesIncludeParams</a></code>
- <code><a href="./src/resources/organization/telemetry-destinations/telemetry-destinations.ts">TelemetryDestinationWorkspacesParams</a></code>

Methods:

- <code title="post /v1/organizations/telemetry_destinations">client.organization.telemetryDestinations.<a href="./src/resources/organization/telemetry-destinations/telemetry-destinations.ts">create</a>({ ...params }) -> TelemetryDestination</code>
- <code title="get /v1/organizations/telemetry_destinations/{destination_id}">client.organization.telemetryDestinations.<a href="./src/resources/organization/telemetry-destinations/telemetry-destinations.ts">retrieve</a>(destinationID) -> TelemetryDestination</code>
- <code title="post /v1/organizations/telemetry_destinations/{destination_id}">client.organization.telemetryDestinations.<a href="./src/resources/organization/telemetry-destinations/telemetry-destinations.ts">update</a>(destinationID, { ...params }) -> TelemetryDestination</code>
- <code title="get /v1/organizations/telemetry_destinations">client.organization.telemetryDestinations.<a href="./src/resources/organization/telemetry-destinations/telemetry-destinations.ts">list</a>({ ...params }) -> TelemetryDestinationsPageCursor</code>
- <code title="delete /v1/organizations/telemetry_destinations/{destination_id}">client.organization.telemetryDestinations.<a href="./src/resources/organization/telemetry-destinations/telemetry-destinations.ts">delete</a>(destinationID) -> DeletedTelemetryDestination</code>
- <code title="post /v1/organizations/telemetry_destinations/{destination_id}/test">client.organization.telemetryDestinations.<a href="./src/resources/organization/telemetry-destinations/telemetry-destinations.ts">test</a>(destinationID) -> TelemetryDestinationTestResponse</code>

### Workspaces

Types:

- <code><a href="./src/resources/organization/telemetry-destinations/workspaces.ts">DeletedTelemetryDestinationWorkspace</a></code>
- <code><a href="./src/resources/organization/telemetry-destinations/workspaces.ts">TelemetryDestinationWorkspace</a></code>

Methods:

- <code title="get /v1/organizations/telemetry_destinations/{destination_id}/workspaces">client.organization.telemetryDestinations.workspaces.<a href="./src/resources/organization/telemetry-destinations/workspaces.ts">list</a>(destinationID, { ...params }) -> TelemetryDestinationWorkspacesPageCursor</code>
- <code title="post /v1/organizations/telemetry_destinations/{destination_id}/workspaces/{workspace_id}">client.organization.telemetryDestinations.workspaces.<a href="./src/resources/organization/telemetry-destinations/workspaces.ts">add</a>(workspaceID, { ...params }) -> TelemetryDestinationWorkspace</code>
- <code title="delete /v1/organizations/telemetry_destinations/{destination_id}/workspaces/{workspace_id}">client.organization.telemetryDestinations.workspaces.<a href="./src/resources/organization/telemetry-destinations/workspaces.ts">remove</a>(workspaceID, { ...params }) -> DeletedTelemetryDestinationWorkspace</code>

## Academy

### Enrollments

Types:

- <code><a href="./src/resources/organization/academy/enrollments.ts">AcademyEnrollment</a></code>
- <code><a href="./src/resources/organization/academy/enrollments.ts">AcademyEnrollmentCompletedStatus</a></code>
- <code><a href="./src/resources/organization/academy/enrollments.ts">AcademyEnrollmentEnrolledStatus</a></code>
- <code><a href="./src/resources/organization/academy/enrollments.ts">AcademyEnrollmentInProgressStatus</a></code>
- <code><a href="./src/resources/organization/academy/enrollments.ts">AcademyEnrollmentStatus</a></code>
- <code><a href="./src/resources/organization/academy/enrollments.ts">AcademyEnrollmentUserActor</a></code>
- <code><a href="./src/resources/organization/academy/enrollments.ts">AcademyEnrollmentWithdrawnStatus</a></code>

Methods:

- <code title="get /v1/organizations/academy/enrollments">client.organization.academy.enrollments.<a href="./src/resources/organization/academy/enrollments.ts">list</a>({ ...params }) -> AcademyEnrollmentsPageCursor</code>

# Beta

Types:

- <code><a href="./src/resources/beta/beta.ts">AnthropicBeta</a></code>
- <code><a href="./src/resources/beta/beta.ts">BetaAPIErrorObject</a></code>
- <code><a href="./src/resources/beta/beta.ts">BetaAuthenticationErrorObject</a></code>
- <code><a href="./src/resources/beta/beta.ts">BetaBillingErrorObject</a></code>
- <code><a href="./src/resources/beta/beta.ts">BetaCMEKNotRuledOutErrorDetails</a></code>
- <code><a href="./src/resources/beta/beta.ts">BetaCMEKOperationUnsupportedErrorDetails</a></code>
- <code><a href="./src/resources/beta/beta.ts">BetaCredentialAlreadyExistsErrorDetails</a></code>
- <code><a href="./src/resources/beta/beta.ts">BetaCredentialAuthRequiredErrorDetails</a></code>
- <code><a href="./src/resources/beta/beta.ts">BetaCredentialHostInUseErrorDetails</a></code>
- <code><a href="./src/resources/beta/beta.ts">BetaCredentialHostNotAllowedErrorDetails</a></code>
- <code><a href="./src/resources/beta/beta.ts">BetaCredentialHostRestrictedErrorDetails</a></code>
- <code><a href="./src/resources/beta/beta.ts">BetaCredentialLimitExceededErrorDetails</a></code>
- <code><a href="./src/resources/beta/beta.ts">BetaCredentialReadOnlyErrorDetails</a></code>
- <code><a href="./src/resources/beta/beta.ts">BetaCurrency</a></code>
- <code><a href="./src/resources/beta/beta.ts">BetaErrorObject</a></code>
- <code><a href="./src/resources/beta/beta.ts">BetaErrorResponse</a></code>
- <code><a href="./src/resources/beta/beta.ts">BetaExternalKeyNotFoundErrorDetails</a></code>
- <code><a href="./src/resources/beta/beta.ts">BetaExternalKeyProviderMismatchErrorDetails</a></code>
- <code><a href="./src/resources/beta/beta.ts">BetaGatewayTimeoutErrorObject</a></code>
- <code><a href="./src/resources/beta/beta.ts">BetaGCPProjectControlledByAnotherOrganizationErrorDetails</a></code>
- <code><a href="./src/resources/beta/beta.ts">BetaGCPProjectNotVerifiedErrorDetails</a></code>
- <code><a href="./src/resources/beta/beta.ts">BetaInvalidRequestErrorObject</a></code>
- <code><a href="./src/resources/beta/beta.ts">BetaIPNotInAllowedRangeErrorDetails</a></code>
- <code><a href="./src/resources/beta/beta.ts">BetaMCPServerNameInvalidErrorDetails</a></code>
- <code><a href="./src/resources/beta/beta.ts">BetaMonetaryAmount</a></code>
- <code><a href="./src/resources/beta/beta.ts">BetaNotFoundErrorObject</a></code>
- <code><a href="./src/resources/beta/beta.ts">BetaOrganizationMCPServersDisabledErrorDetails</a></code>
- <code><a href="./src/resources/beta/beta.ts">BetaOrganizationNotEnrolledInBetaErrorDetails</a></code>
- <code><a href="./src/resources/beta/beta.ts">BetaOverloadedErrorObject</a></code>
- <code><a href="./src/resources/beta/beta.ts">BetaPermissionErrorObject</a></code>
- <code><a href="./src/resources/beta/beta.ts">BetaRateLimitErrorObject</a></code>
- <code><a href="./src/resources/beta/beta.ts">BetaRegionNotSupportedErrorDetails</a></code>
- <code><a href="./src/resources/beta/beta.ts">BetaRemoteSessionsNotEnabledErrorDetails</a></code>
- <code><a href="./src/resources/beta/beta.ts">BetaRequestBodyTimeoutErrorDetails</a></code>
- <code><a href="./src/resources/beta/beta.ts">BetaStorageInUseErrorDetails</a></code>
- <code><a href="./src/resources/beta/beta.ts">BetaStorageNotApprovedErrorDetails</a></code>
- <code><a href="./src/resources/beta/beta.ts">BetaError</a></code>
- <code><a href="./src/resources/beta/beta.ts">BetaAPIError</a></code>
- <code><a href="./src/resources/beta/beta.ts">BetaAuthenticationError</a></code>
- <code><a href="./src/resources/beta/beta.ts">BetaInvalidRequestError</a></code>
- <code><a href="./src/resources/beta/beta.ts">BetaBillingError</a></code>
- <code><a href="./src/resources/beta/beta.ts">BetaGatewayTimeoutError</a></code>
- <code><a href="./src/resources/beta/beta.ts">BetaNotFoundError</a></code>
- <code><a href="./src/resources/beta/beta.ts">BetaOverloadedError</a></code>
- <code><a href="./src/resources/beta/beta.ts">BetaPermissionError</a></code>
- <code><a href="./src/resources/beta/beta.ts">BetaRateLimitError</a></code>
- <code><a href="./src/resources/beta/beta.ts">BetaCMEKNotRuledOutError</a></code>
- <code><a href="./src/resources/beta/beta.ts">BetaCMEKOperationUnsupportedError</a></code>
- <code><a href="./src/resources/beta/beta.ts">BetaCredentialAuthRequiredError</a></code>
- <code><a href="./src/resources/beta/beta.ts">BetaCredentialHostNotAllowedError</a></code>
- <code><a href="./src/resources/beta/beta.ts">BetaCredentialHostRestrictedError</a></code>
- <code><a href="./src/resources/beta/beta.ts">BetaCredentialLimitExceededError</a></code>
- <code><a href="./src/resources/beta/beta.ts">BetaCredentialReadOnlyError</a></code>
- <code><a href="./src/resources/beta/beta.ts">BetaExternalKeyNotFoundError</a></code>
- <code><a href="./src/resources/beta/beta.ts">BetaExternalKeyProviderMismatchError</a></code>
- <code><a href="./src/resources/beta/beta.ts">BetaGCPProjectNotVerifiedError</a></code>
- <code><a href="./src/resources/beta/beta.ts">BetaMCPServerNameInvalidError</a></code>
- <code><a href="./src/resources/beta/beta.ts">BetaOrganizationNotEnrolledInBetaError</a></code>
- <code><a href="./src/resources/beta/beta.ts">BetaRegionNotSupportedError</a></code>
- <code><a href="./src/resources/beta/beta.ts">BetaRequestBodyTimeoutError</a></code>
- <code><a href="./src/resources/beta/beta.ts">BetaStorageNotApprovedError</a></code>
- <code><a href="./src/resources/beta/beta.ts">BetaIPNotInAllowedRangeError</a></code>
- <code><a href="./src/resources/beta/beta.ts">BetaOrganizationMCPServersDisabledError</a></code>
- <code><a href="./src/resources/beta/beta.ts">BetaRemoteSessionsNotEnabledError</a></code>
- <code><a href="./src/resources/beta/beta.ts">BetaCredentialAlreadyExistsError</a></code>
- <code><a href="./src/resources/beta/beta.ts">BetaCredentialHostInUseError</a></code>
- <code><a href="./src/resources/beta/beta.ts">BetaGCPProjectControlledByAnotherOrganizationError</a></code>
- <code><a href="./src/resources/beta/beta.ts">BetaStorageInUseError</a></code>

## Models

Types:

- <code><a href="./src/resources/beta/models.ts">BetaCapabilitySupport</a></code>
- <code><a href="./src/resources/beta/models.ts">BetaCompactionCapability</a></code>
- <code><a href="./src/resources/beta/models.ts">BetaContextManagementCapability</a></code>
- <code><a href="./src/resources/beta/models.ts">BetaEffortCapability</a></code>
- <code><a href="./src/resources/beta/models.ts">BetaModelCapabilities</a></code>
- <code><a href="./src/resources/beta/models.ts">BetaModelInfo</a></code>
- <code><a href="./src/resources/beta/models.ts">BetaModelLine</a></code>
- <code><a href="./src/resources/beta/models.ts">BetaServerToolsCapability</a></code>
- <code><a href="./src/resources/beta/models.ts">BetaThinkingCapability</a></code>
- <code><a href="./src/resources/beta/models.ts">BetaThinkingTypes</a></code>

Methods:

- <code title="get /v1/models/{model_id}">client.beta.models.<a href="./src/resources/beta/models.ts">retrieve</a>(modelID, { ...params }) -> BetaModelInfo</code>
- <code title="get /v1/models">client.beta.models.<a href="./src/resources/beta/models.ts">list</a>({ ...params }) -> BetaModelInfosPage</code>

## Messages

Types:

- <code><a href="./src/resources/beta/messages/messages.ts">BetaAdvisorMessageIterationUsage</a></code>
- <code><a href="./src/resources/beta/messages/messages.ts">BetaAdvisorRedactedResultBlock</a></code>
- <code><a href="./src/resources/beta/messages/messages.ts">BetaAdvisorRedactedResultBlockParam</a></code>
- <code><a href="./src/resources/beta/messages/messages.ts">BetaAdvisorResultBlock</a></code>
- <code><a href="./src/resources/beta/messages/messages.ts">BetaAdvisorResultBlockParam</a></code>
- <code><a href="./src/resources/beta/messages/messages.ts">BetaAdvisorTool20260301</a></code>
- <code><a href="./src/resources/beta/messages/messages.ts">BetaAdvisorToolResultBlock</a></code>
- <code><a href="./src/resources/beta/messages/messages.ts">BetaAdvisorToolResultBlockParam</a></code>
- <code><a href="./src/resources/beta/messages/messages.ts">BetaAdvisorToolResultErrorObject</a></code>
- <code><a href="./src/resources/beta/messages/messages.ts">BetaAdvisorToolResultErrorParam</a></code>
- <code><a href="./src/resources/beta/messages/messages.ts">BetaAllThinkingTurns</a></code>
- <code><a href="./src/resources/beta/messages/messages.ts">BetaAssistantMessageParam</a></code>
- <code><a href="./src/resources/beta/messages/messages.ts">BetaBase64ImageSource</a></code>
- <code><a href="./src/resources/beta/messages/messages.ts">BetaBase64PDFSource</a></code>
- <code><a href="./src/resources/beta/messages/messages.ts">BetaBashCodeExecutionOutputBlock</a></code>
- <code><a href="./src/resources/beta/messages/messages.ts">BetaBashCodeExecutionOutputBlockParam</a></code>
- <code><a href="./src/resources/beta/messages/messages.ts">BetaBashCodeExecutionResultBlock</a></code>
- <code><a href="./src/resources/beta/messages/messages.ts">BetaBashCodeExecutionResultBlockParam</a></code>
- <code><a href="./src/resources/beta/messages/messages.ts">BetaBashCodeExecutionToolResultBlock</a></code>
- <code><a href="./src/resources/beta/messages/messages.ts">BetaBashCodeExecutionToolResultBlockParam</a></code>
- <code><a href="./src/resources/beta/messages/messages.ts">BetaBashCodeExecutionToolResultErrorObject</a></code>
- <code><a href="./src/resources/beta/messages/messages.ts">BetaBashCodeExecutionToolResultErrorParam</a></code>
- <code><a href="./src/resources/beta/messages/messages.ts">BetaBillTo</a></code>
- <code><a href="./src/resources/beta/messages/messages.ts">BetaBillingPolicy</a></code>
- <code><a href="./src/resources/beta/messages/messages.ts">BetaBrowserClickTarget</a></code>
- <code><a href="./src/resources/beta/messages/messages.ts">BetaBrowserCloseTabConfig</a></code>
- <code><a href="./src/resources/beta/messages/messages.ts">BetaBrowserCloseTabInput</a></code>
- <code><a href="./src/resources/beta/messages/messages.ts">BetaBrowserCloseTabToolUseBlock</a></code>
- <code><a href="./src/resources/beta/messages/messages.ts">BetaBrowserCoordinateTarget</a></code>
- <code><a href="./src/resources/beta/messages/messages.ts">BetaBrowserDoubleClickConfig</a></code>
- <code><a href="./src/resources/beta/messages/messages.ts">BetaBrowserDoubleClickInput</a></code>
- <code><a href="./src/resources/beta/messages/messages.ts">BetaBrowserDoubleClickToolUseBlock</a></code>
- <code><a href="./src/resources/beta/messages/messages.ts">BetaBrowserFileUploadConfig</a></code>
- <code><a href="./src/resources/beta/messages/messages.ts">BetaBrowserFileUploadInput</a></code>
- <code><a href="./src/resources/beta/messages/messages.ts">BetaBrowserFileUploadToolUseBlock</a></code>
- <code><a href="./src/resources/beta/messages/messages.ts">BetaBrowserFindConfig</a></code>
- <code><a href="./src/resources/beta/messages/messages.ts">BetaBrowserFindInput</a></code>
- <code><a href="./src/resources/beta/messages/messages.ts">BetaBrowserFindToolUseBlock</a></code>
- <code><a href="./src/resources/beta/messages/messages.ts">BetaBrowserFormInputConfig</a></code>
- <code><a href="./src/resources/beta/messages/messages.ts">BetaBrowserFormInputInput</a></code>
- <code><a href="./src/resources/beta/messages/messages.ts">BetaBrowserFormInputToolUseBlock</a></code>
- <code><a href="./src/resources/beta/messages/messages.ts">BetaBrowserFormInputValue</a></code>
- <code><a href="./src/resources/beta/messages/messages.ts">BetaBrowserGetPageTextConfig</a></code>
- <code><a href="./src/resources/beta/messages/messages.ts">BetaBrowserGetPageTextInput</a></code>
- <code><a href="./src/resources/beta/messages/messages.ts">BetaBrowserGetPageTextToolUseBlock</a></code>
- <code><a href="./src/resources/beta/messages/messages.ts">BetaBrowserHoldKeyConfig</a></code>
- <code><a href="./src/resources/beta/messages/messages.ts">BetaBrowserHoldKeyInput</a></code>
- <code><a href="./src/resources/beta/messages/messages.ts">BetaBrowserHoldKeyToolUseBlock</a></code>
- <code><a href="./src/resources/beta/messages/messages.ts">BetaBrowserHoverConfig</a></code>
- <code><a href="./src/resources/beta/messages/messages.ts">BetaBrowserHoverInput</a></code>
- <code><a href="./src/resources/beta/messages/messages.ts">BetaBrowserHoverToolUseBlock</a></code>
- <code><a href="./src/resources/beta/messages/messages.ts">BetaBrowserJavascriptExecConfig</a></code>
- <code><a href="./src/resources/beta/messages/messages.ts">BetaBrowserJavascriptExecInput</a></code>
- <code><a href="./src/resources/beta/messages/messages.ts">BetaBrowserJavascriptExecToolUseBlock</a></code>
- <code><a href="./src/resources/beta/messages/messages.ts">BetaBrowserKeyConfig</a></code>
- <code><a href="./src/resources/beta/messages/messages.ts">BetaBrowserKeyInput</a></code>
- <code><a href="./src/resources/beta/messages/messages.ts">BetaBrowserKeyToolUseBlock</a></code>
- <code><a href="./src/resources/beta/messages/messages.ts">BetaBrowserLeftClickConfig</a></code>
- <code><a href="./src/resources/beta/messages/messages.ts">BetaBrowserLeftClickDragConfig</a></code>
- <code><a href="./src/resources/beta/messages/messages.ts">BetaBrowserLeftClickDragInput</a></code>
- <code><a href="./src/resources/beta/messages/messages.ts">BetaBrowserLeftClickDragToolUseBlock</a></code>
- <code><a href="./src/resources/beta/messages/messages.ts">BetaBrowserLeftClickInput</a></code>
- <code><a href="./src/resources/beta/messages/messages.ts">BetaBrowserLeftClickToolUseBlock</a></code>
- <code><a href="./src/resources/beta/messages/messages.ts">BetaBrowserLeftMouseDownConfig</a></code>
- <code><a href="./src/resources/beta/messages/messages.ts">BetaBrowserLeftMouseDownInput</a></code>
- <code><a href="./src/resources/beta/messages/messages.ts">BetaBrowserLeftMouseDownToolUseBlock</a></code>
- <code><a href="./src/resources/beta/messages/messages.ts">BetaBrowserLeftMouseUpConfig</a></code>
- <code><a href="./src/resources/beta/messages/messages.ts">BetaBrowserLeftMouseUpInput</a></code>
- <code><a href="./src/resources/beta/messages/messages.ts">BetaBrowserLeftMouseUpToolUseBlock</a></code>
- <code><a href="./src/resources/beta/messages/messages.ts">BetaBrowserListTabsConfig</a></code>
- <code><a href="./src/resources/beta/messages/messages.ts">BetaBrowserListTabsInput</a></code>
- <code><a href="./src/resources/beta/messages/messages.ts">BetaBrowserListTabsToolUseBlock</a></code>
- <code><a href="./src/resources/beta/messages/messages.ts">BetaBrowserMemberInput</a></code>
- <code><a href="./src/resources/beta/messages/messages.ts">BetaBrowserMemberName</a></code>
- <code><a href="./src/resources/beta/messages/messages.ts">BetaBrowserMiddleClickConfig</a></code>
- <code><a href="./src/resources/beta/messages/messages.ts">BetaBrowserMiddleClickInput</a></code>
- <code><a href="./src/resources/beta/messages/messages.ts">BetaBrowserMiddleClickToolUseBlock</a></code>
- <code><a href="./src/resources/beta/messages/messages.ts">BetaBrowserMouseMoveConfig</a></code>
- <code><a href="./src/resources/beta/messages/messages.ts">BetaBrowserMouseMoveInput</a></code>
- <code><a href="./src/resources/beta/messages/messages.ts">BetaBrowserMouseMoveToolUseBlock</a></code>
- <code><a href="./src/resources/beta/messages/messages.ts">BetaBrowserNavigateConfig</a></code>
- <code><a href="./src/resources/beta/messages/messages.ts">BetaBrowserNavigateInput</a></code>
- <code><a href="./src/resources/beta/messages/messages.ts">BetaBrowserNavigateToolUseBlock</a></code>
- <code><a href="./src/resources/beta/messages/messages.ts">BetaBrowserNewTabConfig</a></code>
- <code><a href="./src/resources/beta/messages/messages.ts">BetaBrowserNewTabInput</a></code>
- <code><a href="./src/resources/beta/messages/messages.ts">BetaBrowserNewTabToolUseBlock</a></code>
- <code><a href="./src/resources/beta/messages/messages.ts">BetaBrowserReadConsoleConfig</a></code>
- <code><a href="./src/resources/beta/messages/messages.ts">BetaBrowserReadConsoleInput</a></code>
- <code><a href="./src/resources/beta/messages/messages.ts">BetaBrowserReadConsoleToolUseBlock</a></code>
- <code><a href="./src/resources/beta/messages/messages.ts">BetaBrowserReadNetworkConfig</a></code>
- <code><a href="./src/resources/beta/messages/messages.ts">BetaBrowserReadNetworkInput</a></code>
- <code><a href="./src/resources/beta/messages/messages.ts">BetaBrowserReadNetworkToolUseBlock</a></code>
- <code><a href="./src/resources/beta/messages/messages.ts">BetaBrowserReadPageConfig</a></code>
- <code><a href="./src/resources/beta/messages/messages.ts">BetaBrowserReadPageFilter</a></code>
- <code><a href="./src/resources/beta/messages/messages.ts">BetaBrowserReadPageInput</a></code>
- <code><a href="./src/resources/beta/messages/messages.ts">BetaBrowserReadPageToolUseBlock</a></code>
- <code><a href="./src/resources/beta/messages/messages.ts">BetaBrowserRefTarget</a></code>
- <code><a href="./src/resources/beta/messages/messages.ts">BetaBrowserRightClickConfig</a></code>
- <code><a href="./src/resources/beta/messages/messages.ts">BetaBrowserRightClickInput</a></code>
- <code><a href="./src/resources/beta/messages/messages.ts">BetaBrowserRightClickToolUseBlock</a></code>
- <code><a href="./src/resources/beta/messages/messages.ts">BetaBrowserScreenshotConfig</a></code>
- <code><a href="./src/resources/beta/messages/messages.ts">BetaBrowserScreenshotInput</a></code>
- <code><a href="./src/resources/beta/messages/messages.ts">BetaBrowserScreenshotToolUseBlock</a></code>
- <code><a href="./src/resources/beta/messages/messages.ts">BetaBrowserScrollConfig</a></code>
- <code><a href="./src/resources/beta/messages/messages.ts">BetaBrowserScrollDirection</a></code>
- <code><a href="./src/resources/beta/messages/messages.ts">BetaBrowserScrollInput</a></code>
- <code><a href="./src/resources/beta/messages/messages.ts">BetaBrowserScrollToConfig</a></code>
- <code><a href="./src/resources/beta/messages/messages.ts">BetaBrowserScrollToInput</a></code>
- <code><a href="./src/resources/beta/messages/messages.ts">BetaBrowserScrollToToolUseBlock</a></code>
- <code><a href="./src/resources/beta/messages/messages.ts">BetaBrowserScrollToolUseBlock</a></code>
- <code><a href="./src/resources/beta/messages/messages.ts">BetaBrowserStateBlockParam</a></code>
- <code><a href="./src/resources/beta/messages/messages.ts">BetaBrowserStateChange</a></code>
- <code><a href="./src/resources/beta/messages/messages.ts">BetaBrowserStateChangeDownloadCompleted</a></code>
- <code><a href="./src/resources/beta/messages/messages.ts">BetaBrowserStateChangeDownloadFailed</a></code>
- <code><a href="./src/resources/beta/messages/messages.ts">BetaBrowserStateChangeDownloadStarted</a></code>
- <code><a href="./src/resources/beta/messages/messages.ts">BetaBrowserStateChangeTabOpened</a></code>
- <code><a href="./src/resources/beta/messages/messages.ts">BetaBrowserStateTabEntry</a></code>
- <code><a href="./src/resources/beta/messages/messages.ts">BetaBrowserSwitchTabConfig</a></code>
- <code><a href="./src/resources/beta/messages/messages.ts">BetaBrowserSwitchTabInput</a></code>
- <code><a href="./src/resources/beta/messages/messages.ts">BetaBrowserSwitchTabToolUseBlock</a></code>
- <code><a href="./src/resources/beta/messages/messages.ts">BetaBrowserToolUseBlock</a></code>
- <code><a href="./src/resources/beta/messages/messages.ts">BetaBrowserToolset20260801</a></code>
- <code><a href="./src/resources/beta/messages/messages.ts">BetaBrowserToolsetConfigs</a></code>
- <code><a href="./src/resources/beta/messages/messages.ts">BetaBrowserTripleClickConfig</a></code>
- <code><a href="./src/resources/beta/messages/messages.ts">BetaBrowserTripleClickInput</a></code>
- <code><a href="./src/resources/beta/messages/messages.ts">BetaBrowserTripleClickToolUseBlock</a></code>
- <code><a href="./src/resources/beta/messages/messages.ts">BetaBrowserTypeConfig</a></code>
- <code><a href="./src/resources/beta/messages/messages.ts">BetaBrowserTypeInput</a></code>
- <code><a href="./src/resources/beta/messages/messages.ts">BetaBrowserTypeToolUseBlock</a></code>
- <code><a href="./src/resources/beta/messages/messages.ts">BetaBrowserWaitConfig</a></code>
- <code><a href="./src/resources/beta/messages/messages.ts">BetaBrowserWaitInput</a></code>
- <code><a href="./src/resources/beta/messages/messages.ts">BetaBrowserWaitToolUseBlock</a></code>
- <code><a href="./src/resources/beta/messages/messages.ts">BetaBrowserZoomConfig</a></code>
- <code><a href="./src/resources/beta/messages/messages.ts">BetaBrowserZoomInput</a></code>
- <code><a href="./src/resources/beta/messages/messages.ts">BetaBrowserZoomToolUseBlock</a></code>
- <code><a href="./src/resources/beta/messages/messages.ts">BetaCacheControlEphemeral</a></code>
- <code><a href="./src/resources/beta/messages/messages.ts">BetaCacheCreation</a></code>
- <code><a href="./src/resources/beta/messages/messages.ts">BetaCacheMissMessagesChanged</a></code>
- <code><a href="./src/resources/beta/messages/messages.ts">BetaCacheMissModelChanged</a></code>
- <code><a href="./src/resources/beta/messages/messages.ts">BetaCacheMissPreviousMessageNotFound</a></code>
- <code><a href="./src/resources/beta/messages/messages.ts">BetaCacheMissReason</a></code>
- <code><a href="./src/resources/beta/messages/messages.ts">BetaCacheMissSystemChanged</a></code>
- <code><a href="./src/resources/beta/messages/messages.ts">BetaCacheMissToolsChanged</a></code>
- <code><a href="./src/resources/beta/messages/messages.ts">BetaCacheMissUnavailable</a></code>
- <code><a href="./src/resources/beta/messages/messages.ts">BetaCitationCharLocation</a></code>
- <code><a href="./src/resources/beta/messages/messages.ts">BetaCitationCharLocationParam</a></code>
- <code><a href="./src/resources/beta/messages/messages.ts">BetaCitationConfig</a></code>
- <code><a href="./src/resources/beta/messages/messages.ts">BetaCitationContentBlockLocation</a></code>
- <code><a href="./src/resources/beta/messages/messages.ts">BetaCitationContentBlockLocationParam</a></code>
- <code><a href="./src/resources/beta/messages/messages.ts">BetaCitationPageLocation</a></code>
- <code><a href="./src/resources/beta/messages/messages.ts">BetaCitationPageLocationParam</a></code>
- <code><a href="./src/resources/beta/messages/messages.ts">BetaCitationSearchResultLocation</a></code>
- <code><a href="./src/resources/beta/messages/messages.ts">BetaCitationSearchResultLocationParam</a></code>
- <code><a href="./src/resources/beta/messages/messages.ts">BetaCitationWebSearchResultLocationParam</a></code>
- <code><a href="./src/resources/beta/messages/messages.ts">BetaCitationsConfigParam</a></code>
- <code><a href="./src/resources/beta/messages/messages.ts">BetaCitationsDelta</a></code>
- <code><a href="./src/resources/beta/messages/messages.ts">BetaCitationsWebSearchResultLocation</a></code>
- <code><a href="./src/resources/beta/messages/messages.ts">BetaClearThinking20251015Edit</a></code>
- <code><a href="./src/resources/beta/messages/messages.ts">BetaClearThinking20251015EditResponse</a></code>
- <code><a href="./src/resources/beta/messages/messages.ts">BetaClearToolUses20250919Edit</a></code>
- <code><a href="./src/resources/beta/messages/messages.ts">BetaClearToolUses20250919EditResponse</a></code>
- <code><a href="./src/resources/beta/messages/messages.ts">BetaClientToolUnion</a></code>
- <code><a href="./src/resources/beta/messages/messages.ts">BetaCodeExecutionOutputBlock</a></code>
- <code><a href="./src/resources/beta/messages/messages.ts">BetaCodeExecutionOutputBlockParam</a></code>
- <code><a href="./src/resources/beta/messages/messages.ts">BetaCodeExecutionResultBlock</a></code>
- <code><a href="./src/resources/beta/messages/messages.ts">BetaCodeExecutionResultBlockParam</a></code>
- <code><a href="./src/resources/beta/messages/messages.ts">BetaCodeExecutionTool20250522</a></code>
- <code><a href="./src/resources/beta/messages/messages.ts">BetaCodeExecutionTool20250825</a></code>
- <code><a href="./src/resources/beta/messages/messages.ts">BetaCodeExecutionTool20260120</a></code>
- <code><a href="./src/resources/beta/messages/messages.ts">BetaCodeExecutionTool20260521</a></code>
- <code><a href="./src/resources/beta/messages/messages.ts">BetaCodeExecutionToolResultBlock</a></code>
- <code><a href="./src/resources/beta/messages/messages.ts">BetaCodeExecutionToolResultBlockContent</a></code>
- <code><a href="./src/resources/beta/messages/messages.ts">BetaCodeExecutionToolResultBlockParam</a></code>
- <code><a href="./src/resources/beta/messages/messages.ts">BetaCodeExecutionToolResultBlockParamContent</a></code>
- <code><a href="./src/resources/beta/messages/messages.ts">BetaCodeExecutionToolResultErrorCode</a></code>
- <code><a href="./src/resources/beta/messages/messages.ts">BetaCodeExecutionToolResultErrorObject</a></code>
- <code><a href="./src/resources/beta/messages/messages.ts">BetaCodeExecutionToolResultErrorParam</a></code>
- <code><a href="./src/resources/beta/messages/messages.ts">BetaCompact20260112Edit</a></code>
- <code><a href="./src/resources/beta/messages/messages.ts">BetaCompactionBlock</a></code>
- <code><a href="./src/resources/beta/messages/messages.ts">BetaCompactionBlockParam</a></code>
- <code><a href="./src/resources/beta/messages/messages.ts">BetaCompactionConfig</a></code>
- <code><a href="./src/resources/beta/messages/messages.ts">BetaCompactionContentBlockDelta</a></code>
- <code><a href="./src/resources/beta/messages/messages.ts">BetaCompactionIterationUsage</a></code>
- <code><a href="./src/resources/beta/messages/messages.ts">BetaCompactionStopDetails</a></code>
- <code><a href="./src/resources/beta/messages/messages.ts">BetaComputerCursorPositionConfig</a></code>
- <code><a href="./src/resources/beta/messages/messages.ts">BetaComputerCursorPositionInput</a></code>
- <code><a href="./src/resources/beta/messages/messages.ts">BetaComputerCursorPositionToolUseBlock</a></code>
- <code><a href="./src/resources/beta/messages/messages.ts">BetaComputerDoubleClickConfig</a></code>
- <code><a href="./src/resources/beta/messages/messages.ts">BetaComputerDoubleClickInput</a></code>
- <code><a href="./src/resources/beta/messages/messages.ts">BetaComputerDoubleClickToolUseBlock</a></code>
- <code><a href="./src/resources/beta/messages/messages.ts">BetaComputerHoldKeyConfig</a></code>
- <code><a href="./src/resources/beta/messages/messages.ts">BetaComputerHoldKeyInput</a></code>
- <code><a href="./src/resources/beta/messages/messages.ts">BetaComputerHoldKeyToolUseBlock</a></code>
- <code><a href="./src/resources/beta/messages/messages.ts">BetaComputerKeyConfig</a></code>
- <code><a href="./src/resources/beta/messages/messages.ts">BetaComputerKeyInput</a></code>
- <code><a href="./src/resources/beta/messages/messages.ts">BetaComputerKeyToolUseBlock</a></code>
- <code><a href="./src/resources/beta/messages/messages.ts">BetaComputerLeftClickConfig</a></code>
- <code><a href="./src/resources/beta/messages/messages.ts">BetaComputerLeftClickDragConfig</a></code>
- <code><a href="./src/resources/beta/messages/messages.ts">BetaComputerLeftClickDragInput</a></code>
- <code><a href="./src/resources/beta/messages/messages.ts">BetaComputerLeftClickDragToolUseBlock</a></code>
- <code><a href="./src/resources/beta/messages/messages.ts">BetaComputerLeftClickInput</a></code>
- <code><a href="./src/resources/beta/messages/messages.ts">BetaComputerLeftClickToolUseBlock</a></code>
- <code><a href="./src/resources/beta/messages/messages.ts">BetaComputerLeftMouseDownConfig</a></code>
- <code><a href="./src/resources/beta/messages/messages.ts">BetaComputerLeftMouseDownInput</a></code>
- <code><a href="./src/resources/beta/messages/messages.ts">BetaComputerLeftMouseDownToolUseBlock</a></code>
- <code><a href="./src/resources/beta/messages/messages.ts">BetaComputerLeftMouseUpConfig</a></code>
- <code><a href="./src/resources/beta/messages/messages.ts">BetaComputerLeftMouseUpInput</a></code>
- <code><a href="./src/resources/beta/messages/messages.ts">BetaComputerLeftMouseUpToolUseBlock</a></code>
- <code><a href="./src/resources/beta/messages/messages.ts">BetaComputerMemberInput</a></code>
- <code><a href="./src/resources/beta/messages/messages.ts">BetaComputerMemberName</a></code>
- <code><a href="./src/resources/beta/messages/messages.ts">BetaComputerMiddleClickConfig</a></code>
- <code><a href="./src/resources/beta/messages/messages.ts">BetaComputerMiddleClickInput</a></code>
- <code><a href="./src/resources/beta/messages/messages.ts">BetaComputerMiddleClickToolUseBlock</a></code>
- <code><a href="./src/resources/beta/messages/messages.ts">BetaComputerMouseMoveConfig</a></code>
- <code><a href="./src/resources/beta/messages/messages.ts">BetaComputerMouseMoveInput</a></code>
- <code><a href="./src/resources/beta/messages/messages.ts">BetaComputerMouseMoveToolUseBlock</a></code>
- <code><a href="./src/resources/beta/messages/messages.ts">BetaComputerRightClickConfig</a></code>
- <code><a href="./src/resources/beta/messages/messages.ts">BetaComputerRightClickInput</a></code>
- <code><a href="./src/resources/beta/messages/messages.ts">BetaComputerRightClickToolUseBlock</a></code>
- <code><a href="./src/resources/beta/messages/messages.ts">BetaComputerScreenshotConfig</a></code>
- <code><a href="./src/resources/beta/messages/messages.ts">BetaComputerScreenshotInput</a></code>
- <code><a href="./src/resources/beta/messages/messages.ts">BetaComputerScreenshotToolUseBlock</a></code>
- <code><a href="./src/resources/beta/messages/messages.ts">BetaComputerScrollConfig</a></code>
- <code><a href="./src/resources/beta/messages/messages.ts">BetaComputerScrollDirection</a></code>
- <code><a href="./src/resources/beta/messages/messages.ts">BetaComputerScrollInput</a></code>
- <code><a href="./src/resources/beta/messages/messages.ts">BetaComputerScrollToolUseBlock</a></code>
- <code><a href="./src/resources/beta/messages/messages.ts">BetaComputerToolUseBlock</a></code>
- <code><a href="./src/resources/beta/messages/messages.ts">BetaComputerToolset20260801</a></code>
- <code><a href="./src/resources/beta/messages/messages.ts">BetaComputerToolsetConfigs</a></code>
- <code><a href="./src/resources/beta/messages/messages.ts">BetaComputerTripleClickConfig</a></code>
- <code><a href="./src/resources/beta/messages/messages.ts">BetaComputerTripleClickInput</a></code>
- <code><a href="./src/resources/beta/messages/messages.ts">BetaComputerTripleClickToolUseBlock</a></code>
- <code><a href="./src/resources/beta/messages/messages.ts">BetaComputerTypeConfig</a></code>
- <code><a href="./src/resources/beta/messages/messages.ts">BetaComputerTypeInput</a></code>
- <code><a href="./src/resources/beta/messages/messages.ts">BetaComputerTypeToolUseBlock</a></code>
- <code><a href="./src/resources/beta/messages/messages.ts">BetaComputerWaitConfig</a></code>
- <code><a href="./src/resources/beta/messages/messages.ts">BetaComputerWaitInput</a></code>
- <code><a href="./src/resources/beta/messages/messages.ts">BetaComputerWaitToolUseBlock</a></code>
- <code><a href="./src/resources/beta/messages/messages.ts">BetaComputerZoomConfig</a></code>
- <code><a href="./src/resources/beta/messages/messages.ts">BetaComputerZoomInput</a></code>
- <code><a href="./src/resources/beta/messages/messages.ts">BetaComputerZoomToolUseBlock</a></code>
- <code><a href="./src/resources/beta/messages/messages.ts">BetaContainer</a></code>
- <code><a href="./src/resources/beta/messages/messages.ts">BetaContainerParams</a></code>
- <code><a href="./src/resources/beta/messages/messages.ts">BetaContainerSkill</a></code>
- <code><a href="./src/resources/beta/messages/messages.ts">BetaContainerUploadBlock</a></code>
- <code><a href="./src/resources/beta/messages/messages.ts">BetaContainerUploadBlockParam</a></code>
- <code><a href="./src/resources/beta/messages/messages.ts">BetaContentBlock</a></code>
- <code><a href="./src/resources/beta/messages/messages.ts">BetaContentBlockParam</a></code>
- <code><a href="./src/resources/beta/messages/messages.ts">BetaContentBlockSource</a></code>
- <code><a href="./src/resources/beta/messages/messages.ts">BetaContentBlockSourceContent</a></code>
- <code><a href="./src/resources/beta/messages/messages.ts">BetaContextManagementConfig</a></code>
- <code><a href="./src/resources/beta/messages/messages.ts">BetaContextManagementResponse</a></code>
- <code><a href="./src/resources/beta/messages/messages.ts">BetaCountTokensContextManagementResponse</a></code>
- <code><a href="./src/resources/beta/messages/messages.ts">BetaDiagnostics</a></code>
- <code><a href="./src/resources/beta/messages/messages.ts">BetaDiagnosticsParam</a></code>
- <code><a href="./src/resources/beta/messages/messages.ts">BetaDirectCaller</a></code>
- <code><a href="./src/resources/beta/messages/messages.ts">BetaDocumentBlock</a></code>
- <code><a href="./src/resources/beta/messages/messages.ts">BetaEncryptedCodeExecutionResultBlock</a></code>
- <code><a href="./src/resources/beta/messages/messages.ts">BetaEncryptedCodeExecutionResultBlockParam</a></code>
- <code><a href="./src/resources/beta/messages/messages.ts">BetaEndTurnStopDetails</a></code>
- <code><a href="./src/resources/beta/messages/messages.ts">BetaFallbackBlock</a></code>
- <code><a href="./src/resources/beta/messages/messages.ts">BetaFallbackBlockParam</a></code>
- <code><a href="./src/resources/beta/messages/messages.ts">BetaFallbackCreditNotApplied</a></code>
- <code><a href="./src/resources/beta/messages/messages.ts">BetaFallbackCreditRedeemed</a></code>
- <code><a href="./src/resources/beta/messages/messages.ts">BetaFallbackCreditTokenParam</a></code>
- <code><a href="./src/resources/beta/messages/messages.ts">BetaFallbackCreditUsage</a></code>
- <code><a href="./src/resources/beta/messages/messages.ts">BetaFallbackInfo</a></code>
- <code><a href="./src/resources/beta/messages/messages.ts">BetaFallbackInfoParam</a></code>
- <code><a href="./src/resources/beta/messages/messages.ts">BetaFallbackMessageIterationUsage</a></code>
- <code><a href="./src/resources/beta/messages/messages.ts">BetaFallbackParam</a></code>
- <code><a href="./src/resources/beta/messages/messages.ts">BetaFallbackRefusalTrigger</a></code>
- <code><a href="./src/resources/beta/messages/messages.ts">BetaFallbacksParam</a></code>
- <code><a href="./src/resources/beta/messages/messages.ts">BetaFileDocumentSource</a></code>
- <code><a href="./src/resources/beta/messages/messages.ts">BetaFileImageSource</a></code>
- <code><a href="./src/resources/beta/messages/messages.ts">BetaImageBlockParam</a></code>
- <code><a href="./src/resources/beta/messages/messages.ts">BetaImageTransformationsParam</a></code>
- <code><a href="./src/resources/beta/messages/messages.ts">BetaIncompleteContentBlock</a></code>
- <code><a href="./src/resources/beta/messages/messages.ts">BetaIncompleteMCPToolUseBlock</a></code>
- <code><a href="./src/resources/beta/messages/messages.ts">BetaIncompleteServerToolUseBlock</a></code>
- <code><a href="./src/resources/beta/messages/messages.ts">BetaIncompleteTextBlock</a></code>
- <code><a href="./src/resources/beta/messages/messages.ts">BetaIncompleteThinkingBlock</a></code>
- <code><a href="./src/resources/beta/messages/messages.ts">BetaIncompleteToolUseBlock</a></code>
- <code><a href="./src/resources/beta/messages/messages.ts">BetaInputJSONDelta</a></code>
- <code><a href="./src/resources/beta/messages/messages.ts">BetaJSONOutputFormat</a></code>
- <code><a href="./src/resources/beta/messages/messages.ts">BetaInputTokensClearAtLeast</a></code>
- <code><a href="./src/resources/beta/messages/messages.ts">BetaInputTokensTrigger</a></code>
- <code><a href="./src/resources/beta/messages/messages.ts">BetaInputTransformation</a></code>
- <code><a href="./src/resources/beta/messages/messages.ts">BetaIterationsUsage</a></code>
- <code><a href="./src/resources/beta/messages/messages.ts">BetaJSONOutputFormat</a></code>
- <code><a href="./src/resources/beta/messages/messages.ts">BetaMaxTokensStopDetails</a></code>
- <code><a href="./src/resources/beta/messages/messages.ts">BetaMCPTool</a></code>
- <code><a href="./src/resources/beta/messages/messages.ts">BetaMCPToolConfig</a></code>
- <code><a href="./src/resources/beta/messages/messages.ts">BetaMCPToolDefaultConfig</a></code>
- <code><a href="./src/resources/beta/messages/messages.ts">BetaMCPToolListingBlock</a></code>
- <code><a href="./src/resources/beta/messages/messages.ts">BetaMCPToolListingBlockParam</a></code>
- <code><a href="./src/resources/beta/messages/messages.ts">BetaMCPToolParam</a></code>
- <code><a href="./src/resources/beta/messages/messages.ts">BetaMCPToolResultBlock</a></code>
- <code><a href="./src/resources/beta/messages/messages.ts">BetaMCPToolResultContent</a></code>
- <code><a href="./src/resources/beta/messages/messages.ts">BetaMCPToolResultContentParam</a></code>
- <code><a href="./src/resources/beta/messages/messages.ts">BetaMCPToolResultImageBlock</a></code>
- <code><a href="./src/resources/beta/messages/messages.ts">BetaMCPToolResultImageBlockParam</a></code>
- <code><a href="./src/resources/beta/messages/messages.ts">BetaMCPToolUseBlock</a></code>
- <code><a href="./src/resources/beta/messages/messages.ts">BetaMCPToolUseBlockParam</a></code>
- <code><a href="./src/resources/beta/messages/messages.ts">BetaMCPToolset</a></code>
- <code><a href="./src/resources/beta/messages/messages.ts">BetaMemoryTool20250818</a></code>
- <code><a href="./src/resources/beta/messages/messages.ts">BetaMemoryTool20250818Command</a></code>
- <code><a href="./src/resources/beta/messages/messages.ts">BetaMemoryTool20250818CreateCommand</a></code>
- <code><a href="./src/resources/beta/messages/messages.ts">BetaMemoryTool20250818DeleteCommand</a></code>
- <code><a href="./src/resources/beta/messages/messages.ts">BetaMemoryTool20250818InsertCommand</a></code>
- <code><a href="./src/resources/beta/messages/messages.ts">BetaMemoryTool20250818RenameCommand</a></code>
- <code><a href="./src/resources/beta/messages/messages.ts">BetaMemoryTool20250818StrReplaceCommand</a></code>
- <code><a href="./src/resources/beta/messages/messages.ts">BetaMemoryTool20250818ViewCommand</a></code>
- <code><a href="./src/resources/beta/messages/messages.ts">BetaMessage</a></code>
- <code><a href="./src/resources/beta/messages/messages.ts">BetaMessageContentParam</a></code>
- <code><a href="./src/resources/beta/messages/messages.ts">BetaMessageDeltaUsage</a></code>
- <code><a href="./src/resources/beta/messages/messages.ts">BetaMessageIterationUsage</a></code>
- <code><a href="./src/resources/beta/messages/messages.ts">BetaMessageParam</a></code>
- <code><a href="./src/resources/beta/messages/messages.ts">BetaMessageThreadParam</a></code>
- <code><a href="./src/resources/beta/messages/messages.ts">BetaMessageTokensCount</a></code>
- <code><a href="./src/resources/beta/messages/messages.ts">BetaMetadata</a></code>
- <code><a href="./src/resources/beta/messages/messages.ts">BetaModelContextWindowExceededStopDetails</a></code>
- <code><a href="./src/resources/beta/messages/messages.ts">BetaOutputConfig</a></code>
- <code><a href="./src/resources/beta/messages/messages.ts">BetaOutputTokensDetails</a></code>
- <code><a href="./src/resources/beta/messages/messages.ts">BetaPauseStopDetails</a></code>
- <code><a href="./src/resources/beta/messages/messages.ts">BetaPlainTextSource</a></code>
- <code><a href="./src/resources/beta/messages/messages.ts">BetaRawContentBlockDelta</a></code>
- <code><a href="./src/resources/beta/messages/messages.ts">BetaRawContentBlockDeltaEvent</a></code>
- <code><a href="./src/resources/beta/messages/messages.ts">BetaRawContentBlockStartEvent</a></code>
- <code><a href="./src/resources/beta/messages/messages.ts">BetaRawContentBlockStopEvent</a></code>
- <code><a href="./src/resources/beta/messages/messages.ts">BetaRawMessageDeltaEvent</a></code>
- <code><a href="./src/resources/beta/messages/messages.ts">BetaRawMessageStartEvent</a></code>
- <code><a href="./src/resources/beta/messages/messages.ts">BetaRawMessageStopEvent</a></code>
- <code><a href="./src/resources/beta/messages/messages.ts">BetaRawMessageStreamEvent</a></code>
- <code><a href="./src/resources/beta/messages/messages.ts">BetaRedactedThinkingBlock</a></code>
- <code><a href="./src/resources/beta/messages/messages.ts">BetaRedactedThinkingBlockParam</a></code>
- <code><a href="./src/resources/beta/messages/messages.ts">BetaRefusalStopDetails</a></code>
- <code><a href="./src/resources/beta/messages/messages.ts">BetaRefusalStopDetailsResumption</a></code>
- <code><a href="./src/resources/beta/messages/messages.ts">BetaRequestDocumentBlock</a></code>
- <code><a href="./src/resources/beta/messages/messages.ts">BetaRequestMCPServerToolConfiguration</a></code>
- <code><a href="./src/resources/beta/messages/messages.ts">BetaRequestMCPServerURLDefinition</a></code>
- <code><a href="./src/resources/beta/messages/messages.ts">BetaRequestMCPToolResultBlockParam</a></code>
- <code><a href="./src/resources/beta/messages/messages.ts">BetaRequestToolAdditionBlock</a></code>
- <code><a href="./src/resources/beta/messages/messages.ts">BetaRequestToolRemovalBlock</a></code>
- <code><a href="./src/resources/beta/messages/messages.ts">BetaResponseTool</a></code>
- <code><a href="./src/resources/beta/messages/messages.ts">BetaResponseToolAdditionBlock</a></code>
- <code><a href="./src/resources/beta/messages/messages.ts">BetaResponseToolChangeMCPToolReference</a></code>
- <code><a href="./src/resources/beta/messages/messages.ts">BetaResponseToolChangeMCPToolsetReference</a></code>
- <code><a href="./src/resources/beta/messages/messages.ts">BetaResponseToolChangeToolReference</a></code>
- <code><a href="./src/resources/beta/messages/messages.ts">BetaResponseToolInputSchema</a></code>
- <code><a href="./src/resources/beta/messages/messages.ts">BetaResponseToolRemovalBlock</a></code>
- <code><a href="./src/resources/beta/messages/messages.ts">BetaResponseToolUnion</a></code>
- <code><a href="./src/resources/beta/messages/messages.ts">BetaResumptionAvailable</a></code>
- <code><a href="./src/resources/beta/messages/messages.ts">BetaResumptionAvailableOnOtherModel</a></code>
- <code><a href="./src/resources/beta/messages/messages.ts">BetaResumptionDisabled</a></code>
- <code><a href="./src/resources/beta/messages/messages.ts">BetaResumptionEnabled</a></code>
- <code><a href="./src/resources/beta/messages/messages.ts">BetaResumptionParam</a></code>
- <code><a href="./src/resources/beta/messages/messages.ts">BetaResumptionRequestChangedErrorDetails</a></code>
- <code><a href="./src/resources/beta/messages/messages.ts">BetaResumptionTokenCheckUnavailableErrorDetails</a></code>
- <code><a href="./src/resources/beta/messages/messages.ts">BetaResumptionTokenInvalidErrorDetails</a></code>
- <code><a href="./src/resources/beta/messages/messages.ts">BetaResumptionTokenRequiredErrorDetails</a></code>
- <code><a href="./src/resources/beta/messages/messages.ts">BetaResumptionTokenUnusableErrorDetails</a></code>
- <code><a href="./src/resources/beta/messages/messages.ts">BetaResumptionUnavailable</a></code>
- <code><a href="./src/resources/beta/messages/messages.ts">BetaSchemaEnforcementFailedStopDetails</a></code>
- <code><a href="./src/resources/beta/messages/messages.ts">BetaSearchResultBlockParam</a></code>
- <code><a href="./src/resources/beta/messages/messages.ts">BetaServerTimeoutStopDetails</a></code>
- <code><a href="./src/resources/beta/messages/messages.ts">BetaServerToolCaller</a></code>
- <code><a href="./src/resources/beta/messages/messages.ts">BetaServerToolCaller20260120</a></code>
- <code><a href="./src/resources/beta/messages/messages.ts">BetaServerToolUsage</a></code>
- <code><a href="./src/resources/beta/messages/messages.ts">BetaServerToolUseBlock</a></code>
- <code><a href="./src/resources/beta/messages/messages.ts">BetaServerToolUseBlockParam</a></code>
- <code><a href="./src/resources/beta/messages/messages.ts">BetaSignatureDelta</a></code>
- <code><a href="./src/resources/beta/messages/messages.ts">BetaSkillParams</a></code>
- <code><a href="./src/resources/beta/messages/messages.ts">BetaStopDetails</a></code>
- <code><a href="./src/resources/beta/messages/messages.ts">BetaStopDetailsResumption</a></code>
- <code><a href="./src/resources/beta/messages/messages.ts">BetaStopReason</a></code>
- <code><a href="./src/resources/beta/messages/messages.ts">BetaStopSequenceStopDetails</a></code>
- <code><a href="./src/resources/beta/messages/messages.ts">BetaSummarizeCompaction</a></code>
- <code><a href="./src/resources/beta/messages/messages.ts">BetaSystemMessageOutputConfig</a></code>
- <code><a href="./src/resources/beta/messages/messages.ts">BetaSystemMessageParam</a></code>
- <code><a href="./src/resources/beta/messages/messages.ts">BetaTextBlock</a></code>
- <code><a href="./src/resources/beta/messages/messages.ts">BetaTextBlockParam</a></code>
- <code><a href="./src/resources/beta/messages/messages.ts">BetaTextCitation</a></code>
- <code><a href="./src/resources/beta/messages/messages.ts">BetaTextCitationParam</a></code>
- <code><a href="./src/resources/beta/messages/messages.ts">BetaTextDelta</a></code>
- <code><a href="./src/resources/beta/messages/messages.ts">BetaTextEditorCodeExecutionCreateResultBlock</a></code>
- <code><a href="./src/resources/beta/messages/messages.ts">BetaTextEditorCodeExecutionCreateResultBlockParam</a></code>
- <code><a href="./src/resources/beta/messages/messages.ts">BetaTextEditorCodeExecutionStrReplaceResultBlock</a></code>
- <code><a href="./src/resources/beta/messages/messages.ts">BetaTextEditorCodeExecutionStrReplaceResultBlockParam</a></code>
- <code><a href="./src/resources/beta/messages/messages.ts">BetaTextEditorCodeExecutionToolResultBlock</a></code>
- <code><a href="./src/resources/beta/messages/messages.ts">BetaTextEditorCodeExecutionToolResultBlockParam</a></code>
- <code><a href="./src/resources/beta/messages/messages.ts">BetaTextEditorCodeExecutionToolResultErrorObject</a></code>
- <code><a href="./src/resources/beta/messages/messages.ts">BetaTextEditorCodeExecutionToolResultErrorParam</a></code>
- <code><a href="./src/resources/beta/messages/messages.ts">BetaTextEditorCodeExecutionViewResultBlock</a></code>
- <code><a href="./src/resources/beta/messages/messages.ts">BetaTextEditorCodeExecutionViewResultBlockParam</a></code>
- <code><a href="./src/resources/beta/messages/messages.ts">BetaThinkingBlock</a></code>
- <code><a href="./src/resources/beta/messages/messages.ts">BetaThinkingBlockBinding</a></code>
- <code><a href="./src/resources/beta/messages/messages.ts">BetaThinkingBlockParam</a></code>
- <code><a href="./src/resources/beta/messages/messages.ts">BetaThinkingConfigAdaptive</a></code>
- <code><a href="./src/resources/beta/messages/messages.ts">BetaThinkingConfigBetweenTools</a></code>
- <code><a href="./src/resources/beta/messages/messages.ts">BetaThinkingConfigDisabled</a></code>
- <code><a href="./src/resources/beta/messages/messages.ts">BetaThinkingConfigEnabled</a></code>
- <code><a href="./src/resources/beta/messages/messages.ts">BetaThinkingConfigParam</a></code>
- <code><a href="./src/resources/beta/messages/messages.ts">BetaThinkingDelta</a></code>
- <code><a href="./src/resources/beta/messages/messages.ts">BetaThinkingDroppedInputTransformation</a></code>
- <code><a href="./src/resources/beta/messages/messages.ts">BetaThinkingMismatchAllowedInputTransformation</a></code>
- <code><a href="./src/resources/beta/messages/messages.ts">BetaThinkingPrefixMismatchBehavior</a></code>
- <code><a href="./src/resources/beta/messages/messages.ts">BetaThinkingTurns</a></code>
- <code><a href="./src/resources/beta/messages/messages.ts">BetaThreadContinueParams</a></code>
- <code><a href="./src/resources/beta/messages/messages.ts">BetaThreadCreateParams</a></code>
- <code><a href="./src/resources/beta/messages/messages.ts">BetaTokenTaskBudget</a></code>
- <code><a href="./src/resources/beta/messages/messages.ts">BetaTool</a></code>
- <code><a href="./src/resources/beta/messages/messages.ts">BetaToolBash20241022</a></code>
- <code><a href="./src/resources/beta/messages/messages.ts">BetaToolBash20250124</a></code>
- <code><a href="./src/resources/beta/messages/messages.ts">BetaToolChangeMCPToolReference</a></code>
- <code><a href="./src/resources/beta/messages/messages.ts">BetaToolChangeMCPToolsetReference</a></code>
- <code><a href="./src/resources/beta/messages/messages.ts">BetaToolChangeToolDefinition</a></code>
- <code><a href="./src/resources/beta/messages/messages.ts">BetaToolChangeToolDefinitionParam</a></code>
- <code><a href="./src/resources/beta/messages/messages.ts">BetaToolChangeToolReference</a></code>
- <code><a href="./src/resources/beta/messages/messages.ts">BetaToolChoice</a></code>
- <code><a href="./src/resources/beta/messages/messages.ts">BetaToolChoiceAny</a></code>
- <code><a href="./src/resources/beta/messages/messages.ts">BetaToolChoiceAuto</a></code>
- <code><a href="./src/resources/beta/messages/messages.ts">BetaToolChoiceNone</a></code>
- <code><a href="./src/resources/beta/messages/messages.ts">BetaToolChoiceTool</a></code>
- <code><a href="./src/resources/beta/messages/messages.ts">BetaToolComputerUse20241022</a></code>
- <code><a href="./src/resources/beta/messages/messages.ts">BetaToolComputerUse20250124</a></code>
- <code><a href="./src/resources/beta/messages/messages.ts">BetaToolComputerUse20251124</a></code>
- <code><a href="./src/resources/beta/messages/messages.ts">BetaToolReferenceBlock</a></code>
- <code><a href="./src/resources/beta/messages/messages.ts">BetaToolReferenceBlockParam</a></code>
- <code><a href="./src/resources/beta/messages/messages.ts">BetaToolResultBlockParam</a></code>
- <code><a href="./src/resources/beta/messages/messages.ts">BetaToolSearchToolBm25_20251119</a></code>
- <code><a href="./src/resources/beta/messages/messages.ts">BetaToolSearchToolRegex20251119</a></code>
- <code><a href="./src/resources/beta/messages/messages.ts">BetaToolSearchToolResultBlock</a></code>
- <code><a href="./src/resources/beta/messages/messages.ts">BetaToolSearchToolResultBlockParam</a></code>
- <code><a href="./src/resources/beta/messages/messages.ts">BetaToolSearchToolResultErrorObject</a></code>
- <code><a href="./src/resources/beta/messages/messages.ts">BetaToolSearchToolResultErrorParam</a></code>
- <code><a href="./src/resources/beta/messages/messages.ts">BetaToolSearchToolSearchResultBlock</a></code>
- <code><a href="./src/resources/beta/messages/messages.ts">BetaToolSearchToolSearchResultBlockParam</a></code>
- <code><a href="./src/resources/beta/messages/messages.ts">BetaToolTextEditor20241022</a></code>
- <code><a href="./src/resources/beta/messages/messages.ts">BetaToolTextEditor20250124</a></code>
- <code><a href="./src/resources/beta/messages/messages.ts">BetaToolTextEditor20250429</a></code>
- <code><a href="./src/resources/beta/messages/messages.ts">BetaToolTextEditor20250728</a></code>
- <code><a href="./src/resources/beta/messages/messages.ts">BetaToolUnion</a></code>
- <code><a href="./src/resources/beta/messages/messages.ts">BetaToolUseBlock</a></code>
- <code><a href="./src/resources/beta/messages/messages.ts">BetaToolUseBlockParam</a></code>
- <code><a href="./src/resources/beta/messages/messages.ts">BetaToolUseCaller</a></code>
- <code><a href="./src/resources/beta/messages/messages.ts">BetaToolUseStopDetails</a></code>
- <code><a href="./src/resources/beta/messages/messages.ts">BetaToolUsesKeep</a></code>
- <code><a href="./src/resources/beta/messages/messages.ts">BetaToolUsesTrigger</a></code>
- <code><a href="./src/resources/beta/messages/messages.ts">BetaToolsetToolUseBlock</a></code>
- <code><a href="./src/resources/beta/messages/messages.ts">BetaURLImageSource</a></code>
- <code><a href="./src/resources/beta/messages/messages.ts">BetaURLPDFSource</a></code>
- <code><a href="./src/resources/beta/messages/messages.ts">BetaUsage</a></code>
- <code><a href="./src/resources/beta/messages/messages.ts">BetaUserLocation</a></code>
- <code><a href="./src/resources/beta/messages/messages.ts">BetaUserMessageParam</a></code>
- <code><a href="./src/resources/beta/messages/messages.ts">BetaWaitTool20261101</a></code>
- <code><a href="./src/resources/beta/messages/messages.ts">BetaWebFetchBlock</a></code>
- <code><a href="./src/resources/beta/messages/messages.ts">BetaWebFetchBlockParam</a></code>
- <code><a href="./src/resources/beta/messages/messages.ts">BetaWebFetchTool20250910</a></code>
- <code><a href="./src/resources/beta/messages/messages.ts">BetaWebFetchTool20260209</a></code>
- <code><a href="./src/resources/beta/messages/messages.ts">BetaWebFetchTool20260309</a></code>
- <code><a href="./src/resources/beta/messages/messages.ts">BetaWebFetchTool20260318</a></code>
- <code><a href="./src/resources/beta/messages/messages.ts">BetaWebFetchToolResultBlock</a></code>
- <code><a href="./src/resources/beta/messages/messages.ts">BetaWebFetchToolResultBlockParam</a></code>
- <code><a href="./src/resources/beta/messages/messages.ts">BetaWebFetchToolResultErrorBlock</a></code>
- <code><a href="./src/resources/beta/messages/messages.ts">BetaWebFetchToolResultErrorBlockParam</a></code>
- <code><a href="./src/resources/beta/messages/messages.ts">BetaWebFetchToolResultErrorCode</a></code>
- <code><a href="./src/resources/beta/messages/messages.ts">BetaWebFetchURLSourceAll</a></code>
- <code><a href="./src/resources/beta/messages/messages.ts">BetaWebFetchURLSourceExcept</a></code>
- <code><a href="./src/resources/beta/messages/messages.ts">BetaWebFetchURLSourceNone</a></code>
- <code><a href="./src/resources/beta/messages/messages.ts">BetaWebFetchURLSourceOnly</a></code>
- <code><a href="./src/resources/beta/messages/messages.ts">BetaWebFetchURLSourceToolReference</a></code>
- <code><a href="./src/resources/beta/messages/messages.ts">BetaWebFetchURLSources</a></code>
- <code><a href="./src/resources/beta/messages/messages.ts">BetaWebSearchResultBlock</a></code>
- <code><a href="./src/resources/beta/messages/messages.ts">BetaWebSearchResultBlockParam</a></code>
- <code><a href="./src/resources/beta/messages/messages.ts">BetaWebSearchTool20250305</a></code>
- <code><a href="./src/resources/beta/messages/messages.ts">BetaWebSearchTool20260209</a></code>
- <code><a href="./src/resources/beta/messages/messages.ts">BetaWebSearchTool20260318</a></code>
- <code><a href="./src/resources/beta/messages/messages.ts">BetaWebSearchToolRequestErrorObject</a></code>
- <code><a href="./src/resources/beta/messages/messages.ts">BetaWebSearchToolResultBlock</a></code>
- <code><a href="./src/resources/beta/messages/messages.ts">BetaWebSearchToolResultBlockContent</a></code>
- <code><a href="./src/resources/beta/messages/messages.ts">BetaWebSearchToolResultBlockParam</a></code>
- <code><a href="./src/resources/beta/messages/messages.ts">BetaWebSearchToolResultBlockParamContent</a></code>
- <code><a href="./src/resources/beta/messages/messages.ts">BetaWebSearchToolResultErrorCode</a></code>
- <code><a href="./src/resources/beta/messages/messages.ts">BetaWebSearchToolResultErrorObject</a></code>
- <code><a href="./src/resources/beta/messages/messages.ts">BetaBase64PDFBlock</a></code>
- <code><a href="./src/resources/beta/messages/messages.ts">BetaWebSearchToolResultError</a></code>
- <code><a href="./src/resources/beta/messages/messages.ts">BetaWebSearchToolRequestError</a></code>
- <code><a href="./src/resources/beta/messages/messages.ts">BetaCodeExecutionToolResultError</a></code>
- <code><a href="./src/resources/beta/messages/messages.ts">BetaBashCodeExecutionToolResultError</a></code>
- <code><a href="./src/resources/beta/messages/messages.ts">BetaTextEditorCodeExecutionToolResultError</a></code>
- <code><a href="./src/resources/beta/messages/messages.ts">BetaToolSearchToolResultError</a></code>
- <code><a href="./src/resources/beta/messages/messages.ts">BetaAdvisorToolResultError</a></code>
- <code><a href="./src/resources/beta/messages/messages.ts">BetaResponseToolUseBlockUnion</a></code>
- <code><a href="./src/resources/beta/messages/messages.ts">BetaResponseBrowserToolUseBlock</a></code>
- <code><a href="./src/resources/beta/messages/messages.ts">BetaResponseBrowserCloseTabToolUseBlock</a></code>
- <code><a href="./src/resources/beta/messages/messages.ts">BetaResponseBrowserDoubleClickToolUseBlock</a></code>
- <code><a href="./src/resources/beta/messages/messages.ts">BetaResponseBrowserFileUploadToolUseBlock</a></code>
- <code><a href="./src/resources/beta/messages/messages.ts">BetaResponseBrowserFindToolUseBlock</a></code>
- <code><a href="./src/resources/beta/messages/messages.ts">BetaResponseBrowserFormInputToolUseBlock</a></code>
- <code><a href="./src/resources/beta/messages/messages.ts">BetaResponseBrowserGetPageTextToolUseBlock</a></code>
- <code><a href="./src/resources/beta/messages/messages.ts">BetaResponseBrowserHoldKeyToolUseBlock</a></code>
- <code><a href="./src/resources/beta/messages/messages.ts">BetaResponseBrowserHoverToolUseBlock</a></code>
- <code><a href="./src/resources/beta/messages/messages.ts">BetaResponseBrowserJavascriptExecToolUseBlock</a></code>
- <code><a href="./src/resources/beta/messages/messages.ts">BetaResponseBrowserKeyToolUseBlock</a></code>
- <code><a href="./src/resources/beta/messages/messages.ts">BetaResponseBrowserLeftClickDragToolUseBlock</a></code>
- <code><a href="./src/resources/beta/messages/messages.ts">BetaResponseBrowserLeftClickToolUseBlock</a></code>
- <code><a href="./src/resources/beta/messages/messages.ts">BetaResponseBrowserLeftMouseDownToolUseBlock</a></code>
- <code><a href="./src/resources/beta/messages/messages.ts">BetaResponseBrowserLeftMouseUpToolUseBlock</a></code>
- <code><a href="./src/resources/beta/messages/messages.ts">BetaResponseBrowserListTabsToolUseBlock</a></code>
- <code><a href="./src/resources/beta/messages/messages.ts">BetaResponseBrowserMiddleClickToolUseBlock</a></code>
- <code><a href="./src/resources/beta/messages/messages.ts">BetaResponseBrowserMouseMoveToolUseBlock</a></code>
- <code><a href="./src/resources/beta/messages/messages.ts">BetaResponseBrowserNavigateToolUseBlock</a></code>
- <code><a href="./src/resources/beta/messages/messages.ts">BetaResponseBrowserNewTabToolUseBlock</a></code>
- <code><a href="./src/resources/beta/messages/messages.ts">BetaResponseBrowserReadConsoleToolUseBlock</a></code>
- <code><a href="./src/resources/beta/messages/messages.ts">BetaResponseBrowserReadNetworkToolUseBlock</a></code>
- <code><a href="./src/resources/beta/messages/messages.ts">BetaResponseBrowserReadPageToolUseBlock</a></code>
- <code><a href="./src/resources/beta/messages/messages.ts">BetaResponseBrowserRightClickToolUseBlock</a></code>
- <code><a href="./src/resources/beta/messages/messages.ts">BetaResponseBrowserScreenshotToolUseBlock</a></code>
- <code><a href="./src/resources/beta/messages/messages.ts">BetaResponseBrowserScrollToToolUseBlock</a></code>
- <code><a href="./src/resources/beta/messages/messages.ts">BetaResponseBrowserScrollToolUseBlock</a></code>
- <code><a href="./src/resources/beta/messages/messages.ts">BetaResponseBrowserSwitchTabToolUseBlock</a></code>
- <code><a href="./src/resources/beta/messages/messages.ts">BetaResponseBrowserTripleClickToolUseBlock</a></code>
- <code><a href="./src/resources/beta/messages/messages.ts">BetaResponseBrowserTypeToolUseBlock</a></code>
- <code><a href="./src/resources/beta/messages/messages.ts">BetaResponseBrowserWaitToolUseBlock</a></code>
- <code><a href="./src/resources/beta/messages/messages.ts">BetaResponseBrowserZoomToolUseBlock</a></code>
- <code><a href="./src/resources/beta/messages/messages.ts">BetaResponseComputerToolUseBlock</a></code>
- <code><a href="./src/resources/beta/messages/messages.ts">BetaResponseComputerCursorPositionToolUseBlock</a></code>
- <code><a href="./src/resources/beta/messages/messages.ts">BetaResponseComputerDoubleClickToolUseBlock</a></code>
- <code><a href="./src/resources/beta/messages/messages.ts">BetaResponseComputerHoldKeyToolUseBlock</a></code>
- <code><a href="./src/resources/beta/messages/messages.ts">BetaResponseComputerKeyToolUseBlock</a></code>
- <code><a href="./src/resources/beta/messages/messages.ts">BetaResponseComputerLeftClickDragToolUseBlock</a></code>
- <code><a href="./src/resources/beta/messages/messages.ts">BetaResponseComputerLeftClickToolUseBlock</a></code>
- <code><a href="./src/resources/beta/messages/messages.ts">BetaResponseComputerLeftMouseDownToolUseBlock</a></code>
- <code><a href="./src/resources/beta/messages/messages.ts">BetaResponseComputerLeftMouseUpToolUseBlock</a></code>
- <code><a href="./src/resources/beta/messages/messages.ts">BetaResponseComputerMiddleClickToolUseBlock</a></code>
- <code><a href="./src/resources/beta/messages/messages.ts">BetaResponseComputerMouseMoveToolUseBlock</a></code>
- <code><a href="./src/resources/beta/messages/messages.ts">BetaResponseComputerRightClickToolUseBlock</a></code>
- <code><a href="./src/resources/beta/messages/messages.ts">BetaResponseComputerScreenshotToolUseBlock</a></code>
- <code><a href="./src/resources/beta/messages/messages.ts">BetaResponseComputerScrollToolUseBlock</a></code>
- <code><a href="./src/resources/beta/messages/messages.ts">BetaResponseComputerTripleClickToolUseBlock</a></code>
- <code><a href="./src/resources/beta/messages/messages.ts">BetaResponseComputerTypeToolUseBlock</a></code>
- <code><a href="./src/resources/beta/messages/messages.ts">BetaResponseComputerWaitToolUseBlock</a></code>
- <code><a href="./src/resources/beta/messages/messages.ts">BetaResponseComputerZoomToolUseBlock</a></code>
- <code><a href="./src/resources/beta/messages/messages.ts">BetaResumptionRequestChangedError</a></code>
- <code><a href="./src/resources/beta/messages/messages.ts">BetaResumptionTokenInvalidError</a></code>
- <code><a href="./src/resources/beta/messages/messages.ts">BetaResumptionTokenRequiredError</a></code>
- <code><a href="./src/resources/beta/messages/messages.ts">BetaResumptionTokenUnusableError</a></code>
- <code><a href="./src/resources/beta/messages/messages.ts">BetaResumptionTokenCheckUnavailableError</a></code>

Methods:

- <code title="post /v1/messages">client.beta.messages.<a href="./src/resources/beta/messages/messages.ts">create</a>({ ...params }) -> BetaMessage</code>
- <code title="post /v1/messages/count_tokens">client.beta.messages.<a href="./src/resources/beta/messages/messages.ts">countTokens</a>({ ...params }) -> BetaMessageTokensCount</code>

### Batches

Types:

- <code><a href="./src/resources/beta/messages/batches.ts">BetaDeletedMessageBatch</a></code>
- <code><a href="./src/resources/beta/messages/batches.ts">BetaMessageBatch</a></code>
- <code><a href="./src/resources/beta/messages/batches.ts">BetaMessageBatchCanceledResult</a></code>
- <code><a href="./src/resources/beta/messages/batches.ts">BetaMessageBatchErroredResult</a></code>
- <code><a href="./src/resources/beta/messages/batches.ts">BetaMessageBatchExpiredResult</a></code>
- <code><a href="./src/resources/beta/messages/batches.ts">BetaMessageBatchIndividualResponse</a></code>
- <code><a href="./src/resources/beta/messages/batches.ts">BetaMessageBatchRequestCounts</a></code>
- <code><a href="./src/resources/beta/messages/batches.ts">BetaMessageBatchResult</a></code>
- <code><a href="./src/resources/beta/messages/batches.ts">BetaMessageBatchSucceededResult</a></code>

Methods:

- <code title="post /v1/messages/batches">client.beta.messages.batches.<a href="./src/resources/beta/messages/batches.ts">create</a>({ ...params }) -> BetaMessageBatch</code>
- <code title="get /v1/messages/batches/{message_batch_id}">client.beta.messages.batches.<a href="./src/resources/beta/messages/batches.ts">retrieve</a>(messageBatchID, { ...params }) -> BetaMessageBatch</code>
- <code title="get /v1/messages/batches">client.beta.messages.batches.<a href="./src/resources/beta/messages/batches.ts">list</a>({ ...params }) -> BetaMessageBatchesPage</code>
- <code title="delete /v1/messages/batches/{message_batch_id}">client.beta.messages.batches.<a href="./src/resources/beta/messages/batches.ts">delete</a>(messageBatchID, { ...params }) -> BetaDeletedMessageBatch</code>
- <code title="post /v1/messages/batches/{message_batch_id}/cancel">client.beta.messages.batches.<a href="./src/resources/beta/messages/batches.ts">cancel</a>(messageBatchID, { ...params }) -> BetaMessageBatch</code>
- <code title="get /v1/messages/batches/{message_batch_id}/results">client.beta.messages.batches.<a href="./src/resources/beta/messages/batches.ts">results</a>(messageBatchID, { ...params }) -> BetaMessageBatchIndividualResponse</code>

## Agents

Types:

- <code><a href="./src/resources/beta/agents/agents.ts">BetaManagedAgentsAdvisor</a></code>
- <code><a href="./src/resources/beta/agents/agents.ts">BetaManagedAgentsAgent</a></code>
- <code><a href="./src/resources/beta/agents/agents.ts">BetaManagedAgentsAgentReference</a></code>
- <code><a href="./src/resources/beta/agents/agents.ts">BetaManagedAgentsAgentToolConfig</a></code>
- <code><a href="./src/resources/beta/agents/agents.ts">BetaManagedAgentsAgentToolConfigParams</a></code>
- <code><a href="./src/resources/beta/agents/agents.ts">BetaManagedAgentsAgentToolsetDefaultConfig</a></code>
- <code><a href="./src/resources/beta/agents/agents.ts">BetaManagedAgentsAgentToolsetDefaultConfigParams</a></code>
- <code><a href="./src/resources/beta/agents/agents.ts">BetaManagedAgentsAgentToolset20260401</a></code>
- <code><a href="./src/resources/beta/agents/agents.ts">BetaManagedAgentsAgentToolset20260401BashInput</a></code>
- <code><a href="./src/resources/beta/agents/agents.ts">BetaManagedAgentsAgentToolset20260401EditInput</a></code>
- <code><a href="./src/resources/beta/agents/agents.ts">BetaManagedAgentsAgentToolset20260401GlobInput</a></code>
- <code><a href="./src/resources/beta/agents/agents.ts">BetaManagedAgentsAgentToolset20260401GrepInput</a></code>
- <code><a href="./src/resources/beta/agents/agents.ts">BetaManagedAgentsAgentToolset20260401Params</a></code>
- <code><a href="./src/resources/beta/agents/agents.ts">BetaManagedAgentsAgentToolset20260401ReadInput</a></code>
- <code><a href="./src/resources/beta/agents/agents.ts">BetaManagedAgentsAgentToolset20260401WriteInput</a></code>
- <code><a href="./src/resources/beta/agents/agents.ts">BetaManagedAgentsAlwaysAllowPolicy</a></code>
- <code><a href="./src/resources/beta/agents/agents.ts">BetaManagedAgentsAlwaysAskPolicy</a></code>
- <code><a href="./src/resources/beta/agents/agents.ts">BetaManagedAgentsAnthropicSkill</a></code>
- <code><a href="./src/resources/beta/agents/agents.ts">BetaManagedAgentsAnthropicSkillParams</a></code>
- <code><a href="./src/resources/beta/agents/agents.ts">BetaManagedAgentsAutoPolicy</a></code>
- <code><a href="./src/resources/beta/agents/agents.ts">BetaManagedAgentsAWSRoleExecutionIdentity</a></code>
- <code><a href="./src/resources/beta/agents/agents.ts">BetaManagedAgentsAWSRoleExecutionIdentityParams</a></code>
- <code><a href="./src/resources/beta/agents/agents.ts">BetaManagedAgentsBashToolConfig</a></code>
- <code><a href="./src/resources/beta/agents/agents.ts">BetaManagedAgentsBashToolConfigParams</a></code>
- <code><a href="./src/resources/beta/agents/agents.ts">BetaManagedAgentsCustomSkill</a></code>
- <code><a href="./src/resources/beta/agents/agents.ts">BetaManagedAgentsCustomSkillParams</a></code>
- <code><a href="./src/resources/beta/agents/agents.ts">BetaManagedAgentsCustomTool</a></code>
- <code><a href="./src/resources/beta/agents/agents.ts">BetaManagedAgentsCustomToolInputSchema</a></code>
- <code><a href="./src/resources/beta/agents/agents.ts">BetaManagedAgentsCustomToolParams</a></code>
- <code><a href="./src/resources/beta/agents/agents.ts">BetaManagedAgentsEditToolConfig</a></code>
- <code><a href="./src/resources/beta/agents/agents.ts">BetaManagedAgentsEditToolConfigParams</a></code>
- <code><a href="./src/resources/beta/agents/agents.ts">BetaManagedAgentsEffortHigh</a></code>
- <code><a href="./src/resources/beta/agents/agents.ts">BetaManagedAgentsEffortLow</a></code>
- <code><a href="./src/resources/beta/agents/agents.ts">BetaManagedAgentsEffortMax</a></code>
- <code><a href="./src/resources/beta/agents/agents.ts">BetaManagedAgentsEffortMedium</a></code>
- <code><a href="./src/resources/beta/agents/agents.ts">BetaManagedAgentsEffortXhigh</a></code>
- <code><a href="./src/resources/beta/agents/agents.ts">BetaManagedAgentsExecutionIdentity</a></code>
- <code><a href="./src/resources/beta/agents/agents.ts">BetaManagedAgentsExecutionIdentityParams</a></code>
- <code><a href="./src/resources/beta/agents/agents.ts">BetaManagedAgentsGlobToolConfig</a></code>
- <code><a href="./src/resources/beta/agents/agents.ts">BetaManagedAgentsGlobToolConfigParams</a></code>
- <code><a href="./src/resources/beta/agents/agents.ts">BetaManagedAgentsGrepToolConfig</a></code>
- <code><a href="./src/resources/beta/agents/agents.ts">BetaManagedAgentsGrepToolConfigParams</a></code>
- <code><a href="./src/resources/beta/agents/agents.ts">BetaManagedAgentsMCPServerURLDefinition</a></code>
- <code><a href="./src/resources/beta/agents/agents.ts">BetaManagedAgentsMCPToolConfig</a></code>
- <code><a href="./src/resources/beta/agents/agents.ts">BetaManagedAgentsMCPToolConfigParams</a></code>
- <code><a href="./src/resources/beta/agents/agents.ts">BetaManagedAgentsMCPToolset</a></code>
- <code><a href="./src/resources/beta/agents/agents.ts">BetaManagedAgentsMCPToolsetDefaultConfig</a></code>
- <code><a href="./src/resources/beta/agents/agents.ts">BetaManagedAgentsMCPToolsetDefaultConfigParams</a></code>
- <code><a href="./src/resources/beta/agents/agents.ts">BetaManagedAgentsMCPToolsetParams</a></code>
- <code><a href="./src/resources/beta/agents/agents.ts">BetaManagedAgentsModel</a></code>
- <code><a href="./src/resources/beta/agents/agents.ts">BetaManagedAgentsModelConfig</a></code>
- <code><a href="./src/resources/beta/agents/agents.ts">BetaManagedAgentsModelConfigParams</a></code>
- <code><a href="./src/resources/beta/agents/agents.ts">BetaManagedAgentsMultiagentAdvisor</a></code>
- <code><a href="./src/resources/beta/agents/agents.ts">BetaManagedAgentsMultiagentAdvisorDisabled</a></code>
- <code><a href="./src/resources/beta/agents/agents.ts">BetaManagedAgentsMultiagentAdvisorDisabledParams</a></code>
- <code><a href="./src/resources/beta/agents/agents.ts">BetaManagedAgentsMultiagentAdvisorEnabled</a></code>
- <code><a href="./src/resources/beta/agents/agents.ts">BetaManagedAgentsMultiagentAdvisorEnabledParams</a></code>
- <code><a href="./src/resources/beta/agents/agents.ts">BetaManagedAgentsMultiagentAdvisorParams</a></code>
- <code><a href="./src/resources/beta/agents/agents.ts">BetaManagedAgentsMultiagentCoordinator</a></code>
- <code><a href="./src/resources/beta/agents/agents.ts">BetaManagedAgentsMultiagentCoordinatorParams</a></code>
- <code><a href="./src/resources/beta/agents/agents.ts">BetaManagedAgentsMultiagentInlineAgents</a></code>
- <code><a href="./src/resources/beta/agents/agents.ts">BetaManagedAgentsMultiagentInlineAgentsDisabled</a></code>
- <code><a href="./src/resources/beta/agents/agents.ts">BetaManagedAgentsMultiagentInlineAgentsDisabledParams</a></code>
- <code><a href="./src/resources/beta/agents/agents.ts">BetaManagedAgentsMultiagentInlineAgentsEnabled</a></code>
- <code><a href="./src/resources/beta/agents/agents.ts">BetaManagedAgentsMultiagentInlineAgentsEnabledParams</a></code>
- <code><a href="./src/resources/beta/agents/agents.ts">BetaManagedAgentsMultiagentInlineAgentsParams</a></code>
- <code><a href="./src/resources/beta/agents/agents.ts">BetaManagedAgentsMultiagentPredefinedAgentParams</a></code>
- <code><a href="./src/resources/beta/agents/agents.ts">BetaManagedAgentsMultiagentSelfParams</a></code>
- <code><a href="./src/resources/beta/agents/agents.ts">BetaManagedAgentsMultiagentSubagents</a></code>
- <code><a href="./src/resources/beta/agents/agents.ts">BetaManagedAgentsMultiagentSubagentsDisabled</a></code>
- <code><a href="./src/resources/beta/agents/agents.ts">BetaManagedAgentsMultiagentSubagentsDisabledParams</a></code>
- <code><a href="./src/resources/beta/agents/agents.ts">BetaManagedAgentsMultiagentSubagentsEnabled</a></code>
- <code><a href="./src/resources/beta/agents/agents.ts">BetaManagedAgentsMultiagentSubagentsEnabledParams</a></code>
- <code><a href="./src/resources/beta/agents/agents.ts">BetaManagedAgentsMultiagentSubagentsParams</a></code>
- <code><a href="./src/resources/beta/agents/agents.ts">BetaManagedAgentsMultiagentWorkflows</a></code>
- <code><a href="./src/resources/beta/agents/agents.ts">BetaManagedAgentsMultiagentWorkflowsDisabled</a></code>
- <code><a href="./src/resources/beta/agents/agents.ts">BetaManagedAgentsMultiagentWorkflowsDisabledParams</a></code>
- <code><a href="./src/resources/beta/agents/agents.ts">BetaManagedAgentsMultiagentWorkflowsEnabled</a></code>
- <code><a href="./src/resources/beta/agents/agents.ts">BetaManagedAgentsMultiagentWorkflowsEnabledParams</a></code>
- <code><a href="./src/resources/beta/agents/agents.ts">BetaManagedAgentsMultiagentWorkflowsParams</a></code>
- <code><a href="./src/resources/beta/agents/agents.ts">BetaManagedAgentsMultiagent20261001</a></code>
- <code><a href="./src/resources/beta/agents/agents.ts">BetaManagedAgentsMultiagent20261001Params</a></code>
- <code><a href="./src/resources/beta/agents/agents.ts">BetaManagedAgentsReadToolConfig</a></code>
- <code><a href="./src/resources/beta/agents/agents.ts">BetaManagedAgentsReadToolConfigParams</a></code>
- <code><a href="./src/resources/beta/agents/agents.ts">BetaManagedAgentsServiceAccountExecutionIdentity</a></code>
- <code><a href="./src/resources/beta/agents/agents.ts">BetaManagedAgentsServiceAccountExecutionIdentityParams</a></code>
- <code><a href="./src/resources/beta/agents/agents.ts">BetaManagedAgentsSessionThreadAgent</a></code>
- <code><a href="./src/resources/beta/agents/agents.ts">BetaManagedAgentsSkillParams</a></code>
- <code><a href="./src/resources/beta/agents/agents.ts">BetaManagedAgentsURLMCPServerParams</a></code>
- <code><a href="./src/resources/beta/agents/agents.ts">BetaManagedAgentsUserLocation</a></code>
- <code><a href="./src/resources/beta/agents/agents.ts">BetaManagedAgentsWebFetchToolConfig</a></code>
- <code><a href="./src/resources/beta/agents/agents.ts">BetaManagedAgentsWebFetchToolConfigParams</a></code>
- <code><a href="./src/resources/beta/agents/agents.ts">BetaManagedAgentsWebFetchURLSourceAll</a></code>
- <code><a href="./src/resources/beta/agents/agents.ts">BetaManagedAgentsWebFetchURLSourceExcept</a></code>
- <code><a href="./src/resources/beta/agents/agents.ts">BetaManagedAgentsWebFetchURLSourceNone</a></code>
- <code><a href="./src/resources/beta/agents/agents.ts">BetaManagedAgentsWebFetchURLSourceOnly</a></code>
- <code><a href="./src/resources/beta/agents/agents.ts">BetaManagedAgentsWebFetchURLSourceShorthand</a></code>
- <code><a href="./src/resources/beta/agents/agents.ts">BetaManagedAgentsWebFetchURLSourceToolFilter</a></code>
- <code><a href="./src/resources/beta/agents/agents.ts">BetaManagedAgentsWebFetchURLSourceToolFilterParams</a></code>
- <code><a href="./src/resources/beta/agents/agents.ts">BetaManagedAgentsWebFetchURLSourceToolReference</a></code>
- <code><a href="./src/resources/beta/agents/agents.ts">BetaManagedAgentsWebFetchURLSourceUserInput</a></code>
- <code><a href="./src/resources/beta/agents/agents.ts">BetaManagedAgentsWebFetchURLSourceUserInputParams</a></code>
- <code><a href="./src/resources/beta/agents/agents.ts">BetaManagedAgentsWebFetchURLSources</a></code>
- <code><a href="./src/resources/beta/agents/agents.ts">BetaManagedAgentsWebFetchURLSourcesParams</a></code>
- <code><a href="./src/resources/beta/agents/agents.ts">BetaManagedAgentsWebSearchToolConfig</a></code>
- <code><a href="./src/resources/beta/agents/agents.ts">BetaManagedAgentsWebSearchToolConfigParams</a></code>
- <code><a href="./src/resources/beta/agents/agents.ts">BetaManagedAgentsWriteToolConfig</a></code>
- <code><a href="./src/resources/beta/agents/agents.ts">BetaManagedAgentsWriteToolConfigParams</a></code>

Methods:

- <code title="post /v1/agents">client.beta.agents.<a href="./src/resources/beta/agents/agents.ts">create</a>({ ...params }) -> BetaManagedAgentsAgent</code>
- <code title="get /v1/agents/{agent_id}">client.beta.agents.<a href="./src/resources/beta/agents/agents.ts">retrieve</a>(agentID, { ...params }) -> BetaManagedAgentsAgent</code>
- <code title="post /v1/agents/{agent_id}">client.beta.agents.<a href="./src/resources/beta/agents/agents.ts">update</a>(agentID, { ...params }) -> BetaManagedAgentsAgent</code>
- <code title="get /v1/agents">client.beta.agents.<a href="./src/resources/beta/agents/agents.ts">list</a>({ ...params }) -> BetaManagedAgentsAgentsPageCursor</code>
- <code title="post /v1/agents/{agent_id}/archive">client.beta.agents.<a href="./src/resources/beta/agents/agents.ts">archive</a>(agentID, { ...params }) -> BetaManagedAgentsAgent</code>

### Versions

Methods:

- <code title="get /v1/agents/{agent_id}/versions">client.beta.agents.versions.<a href="./src/resources/beta/agents/versions.ts">list</a>(agentID, { ...params }) -> BetaManagedAgentsAgentsPageCursor</code>

## Environments

Types:

- <code><a href="./src/resources/beta/environments/environments.ts">BetaCloudConfig</a></code>
- <code><a href="./src/resources/beta/environments/environments.ts">BetaCloudConfigParams</a></code>
- <code><a href="./src/resources/beta/environments/environments.ts">BetaEnvironment</a></code>
- <code><a href="./src/resources/beta/environments/environments.ts">BetaEnvironmentArchivedErrorDetails</a></code>
- <code><a href="./src/resources/beta/environments/environments.ts">BetaEnvironmentCreateDisabledErrorDetails</a></code>
- <code><a href="./src/resources/beta/environments/environments.ts">BetaEnvironmentDeleteResponse</a></code>
- <code><a href="./src/resources/beta/environments/environments.ts">BetaEnvironmentNotFoundErrorDetails</a></code>
- <code><a href="./src/resources/beta/environments/environments.ts">BetaEnvironmentUpdateDisabledErrorDetails</a></code>
- <code><a href="./src/resources/beta/environments/environments.ts">BetaInvalidConfigTypeChangeErrorDetails</a></code>
- <code><a href="./src/resources/beta/environments/environments.ts">BetaInvalidMetadataErrorDetails</a></code>
- <code><a href="./src/resources/beta/environments/environments.ts">BetaLimitedNetwork</a></code>
- <code><a href="./src/resources/beta/environments/environments.ts">BetaLimitedNetworkParams</a></code>
- <code><a href="./src/resources/beta/environments/environments.ts">BetaPackages</a></code>
- <code><a href="./src/resources/beta/environments/environments.ts">BetaPackagesParams</a></code>
- <code><a href="./src/resources/beta/environments/environments.ts">BetaSelfHostedConfig</a></code>
- <code><a href="./src/resources/beta/environments/environments.ts">BetaSelfHostedConfigParams</a></code>
- <code><a href="./src/resources/beta/environments/environments.ts">BetaUnrestrictedNetwork</a></code>
- <code><a href="./src/resources/beta/environments/environments.ts">BetaEnvironmentArchivedError</a></code>
- <code><a href="./src/resources/beta/environments/environments.ts">BetaInvalidConfigTypeChangeError</a></code>
- <code><a href="./src/resources/beta/environments/environments.ts">BetaInvalidMetadataError</a></code>
- <code><a href="./src/resources/beta/environments/environments.ts">BetaEnvironmentCreateDisabledError</a></code>
- <code><a href="./src/resources/beta/environments/environments.ts">BetaEnvironmentUpdateDisabledError</a></code>
- <code><a href="./src/resources/beta/environments/environments.ts">BetaEnvironmentNotFoundError</a></code>

Methods:

- <code title="post /v1/environments">client.beta.environments.<a href="./src/resources/beta/environments/environments.ts">create</a>({ ...params }) -> BetaEnvironment</code>
- <code title="get /v1/environments/{environment_id}">client.beta.environments.<a href="./src/resources/beta/environments/environments.ts">retrieve</a>(environmentID, { ...params }) -> BetaEnvironment</code>
- <code title="post /v1/environments/{environment_id}">client.beta.environments.<a href="./src/resources/beta/environments/environments.ts">update</a>(environmentID, { ...params }) -> BetaEnvironment</code>
- <code title="get /v1/environments">client.beta.environments.<a href="./src/resources/beta/environments/environments.ts">list</a>({ ...params }) -> BetaEnvironmentsPageCursor</code>
- <code title="delete /v1/environments/{environment_id}">client.beta.environments.<a href="./src/resources/beta/environments/environments.ts">delete</a>(environmentID, { ...params }) -> BetaEnvironmentDeleteResponse</code>
- <code title="post /v1/environments/{environment_id}/archive">client.beta.environments.<a href="./src/resources/beta/environments/environments.ts">archive</a>(environmentID, { ...params }) -> BetaEnvironment</code>

### Work

Types:

- <code><a href="./src/resources/beta/environments/work.ts">BetaHeartbeatPreconditionFailedErrorDetails</a></code>
- <code><a href="./src/resources/beta/environments/work.ts">BetaSelfHostedWork</a></code>
- <code><a href="./src/resources/beta/environments/work.ts">BetaSelfHostedWorkHeartbeatResponse</a></code>
- <code><a href="./src/resources/beta/environments/work.ts">BetaSelfHostedWorkListResponse</a></code>
- <code><a href="./src/resources/beta/environments/work.ts">BetaSelfHostedWorkQueueStats</a></code>
- <code><a href="./src/resources/beta/environments/work.ts">BetaSelfHostedWorkStopRequest</a></code>
- <code><a href="./src/resources/beta/environments/work.ts">BetaSelfHostedWorkUpdateRequest</a></code>
- <code><a href="./src/resources/beta/environments/work.ts">BetaSessionWorkData</a></code>
- <code><a href="./src/resources/beta/environments/work.ts">BetaWorkLeaseState</a></code>
- <code><a href="./src/resources/beta/environments/work.ts">BetaHeartbeatPreconditionFailedError</a></code>

Methods:

- <code title="get /v1/environments/{environment_id}/work/{work_id}">client.beta.environments.work.<a href="./src/resources/beta/environments/work.ts">retrieve</a>(workID, { ...params }) -> BetaSelfHostedWork</code>
- <code title="post /v1/environments/{environment_id}/work/{work_id}">client.beta.environments.work.<a href="./src/resources/beta/environments/work.ts">update</a>(workID, { ...params }) -> BetaSelfHostedWork</code>
- <code title="get /v1/environments/{environment_id}/work">client.beta.environments.work.<a href="./src/resources/beta/environments/work.ts">list</a>(environmentID, { ...params }) -> BetaSelfHostedWorksPageCursor</code>
- <code title="post /v1/environments/{environment_id}/work/{work_id}/ack">client.beta.environments.work.<a href="./src/resources/beta/environments/work.ts">ack</a>(workID, { ...params }) -> BetaSelfHostedWork</code>
- <code title="post /v1/environments/{environment_id}/work/{work_id}/heartbeat">client.beta.environments.work.<a href="./src/resources/beta/environments/work.ts">heartbeat</a>(workID, { ...params }) -> BetaSelfHostedWorkHeartbeatResponse</code>
- <code title="get /v1/environments/{environment_id}/work/poll">client.beta.environments.work.<a href="./src/resources/beta/environments/work.ts">poll</a>(environmentID, { ...params }) -> BetaSelfHostedWork | null</code>
- <code title="get /v1/environments/{environment_id}/work/stats">client.beta.environments.work.<a href="./src/resources/beta/environments/work.ts">stats</a>(environmentID, { ...params }) -> BetaSelfHostedWorkQueueStats</code>
- <code title="post /v1/environments/{environment_id}/work/{work_id}/stop">client.beta.environments.work.<a href="./src/resources/beta/environments/work.ts">stop</a>(workID, { ...params }) -> BetaSelfHostedWork</code>

## Sessions

Types:

- <code><a href="./src/resources/beta/sessions/sessions.ts">BetaManagedAgentsAdvisorParams</a></code>
- <code><a href="./src/resources/beta/sessions/sessions.ts">BetaManagedAgentsAgentMessagePreview</a></code>
- <code><a href="./src/resources/beta/sessions/sessions.ts">BetaManagedAgentsAgentParams</a></code>
- <code><a href="./src/resources/beta/sessions/sessions.ts">BetaManagedAgentsAgentThinkingPreview</a></code>
- <code><a href="./src/resources/beta/sessions/sessions.ts">BetaManagedAgentsAgentWithOverridesParams</a></code>
- <code><a href="./src/resources/beta/sessions/sessions.ts">BetaManagedAgentsBranchCheckout</a></code>
- <code><a href="./src/resources/beta/sessions/sessions.ts">BetaManagedAgentsBudgetLimit</a></code>
- <code><a href="./src/resources/beta/sessions/sessions.ts">BetaManagedAgentsCacheCreationUsage</a></code>
- <code><a href="./src/resources/beta/sessions/sessions.ts">BetaManagedAgentsCommitCheckout</a></code>
- <code><a href="./src/resources/beta/sessions/sessions.ts">BetaManagedAgentsDeletedSession</a></code>
- <code><a href="./src/resources/beta/sessions/sessions.ts">BetaManagedAgentsDeltaContent</a></code>
- <code><a href="./src/resources/beta/sessions/sessions.ts">BetaManagedAgentsDeltaEvent</a></code>
- <code><a href="./src/resources/beta/sessions/sessions.ts">BetaManagedAgentsDeltaType</a></code>
- <code><a href="./src/resources/beta/sessions/sessions.ts">BetaManagedAgentsFileResourceParams</a></code>
- <code><a href="./src/resources/beta/sessions/sessions.ts">BetaManagedAgentsGitHubRepositoryResourceParams</a></code>
- <code><a href="./src/resources/beta/sessions/sessions.ts">BetaManagedAgentsMemoryStoreResourceParam</a></code>
- <code><a href="./src/resources/beta/sessions/sessions.ts">BetaManagedAgentsMultiagent</a></code>
- <code><a href="./src/resources/beta/sessions/sessions.ts">BetaManagedAgentsMultiagentParams</a></code>
- <code><a href="./src/resources/beta/sessions/sessions.ts">BetaManagedAgentsMultiagentRosterEntryParams</a></code>
- <code><a href="./src/resources/beta/sessions/sessions.ts">BetaManagedAgentsOutcomeEvaluationResource</a></code>
- <code><a href="./src/resources/beta/sessions/sessions.ts">BetaManagedAgentsServerToolUsage</a></code>
- <code><a href="./src/resources/beta/sessions/sessions.ts">BetaManagedAgentsSession</a></code>
- <code><a href="./src/resources/beta/sessions/sessions.ts">BetaManagedAgentsSessionAgent</a></code>
- <code><a href="./src/resources/beta/sessions/sessions.ts">BetaManagedAgentsSessionAgentUpdate</a></code>
- <code><a href="./src/resources/beta/sessions/sessions.ts">BetaManagedAgentsSessionAsyncTools</a></code>
- <code><a href="./src/resources/beta/sessions/sessions.ts">BetaManagedAgentsSessionAsyncToolsDisabled</a></code>
- <code><a href="./src/resources/beta/sessions/sessions.ts">BetaManagedAgentsSessionAsyncToolsDisabledParams</a></code>
- <code><a href="./src/resources/beta/sessions/sessions.ts">BetaManagedAgentsSessionAsyncToolsEnabled</a></code>
- <code><a href="./src/resources/beta/sessions/sessions.ts">BetaManagedAgentsSessionAsyncToolsEnabledParams</a></code>
- <code><a href="./src/resources/beta/sessions/sessions.ts">BetaManagedAgentsSessionAsyncToolsParams</a></code>
- <code><a href="./src/resources/beta/sessions/sessions.ts">BetaManagedAgentsSessionMultiagent</a></code>
- <code><a href="./src/resources/beta/sessions/sessions.ts">BetaManagedAgentsSessionMultiagentCoordinator</a></code>
- <code><a href="./src/resources/beta/sessions/sessions.ts">BetaManagedAgentsSessionMultiagentSubagents</a></code>
- <code><a href="./src/resources/beta/sessions/sessions.ts">BetaManagedAgentsSessionMultiagentSubagentsEnabled</a></code>
- <code><a href="./src/resources/beta/sessions/sessions.ts">BetaManagedAgentsSessionMultiagentWorkflows</a></code>
- <code><a href="./src/resources/beta/sessions/sessions.ts">BetaManagedAgentsSessionMultiagentWorkflowsEnabled</a></code>
- <code><a href="./src/resources/beta/sessions/sessions.ts">BetaManagedAgentsSessionMultiagent20261001</a></code>
- <code><a href="./src/resources/beta/sessions/sessions.ts">BetaManagedAgentsSessionStats</a></code>
- <code><a href="./src/resources/beta/sessions/sessions.ts">BetaManagedAgentsSessionUpdatedEvent</a></code>
- <code><a href="./src/resources/beta/sessions/sessions.ts">BetaManagedAgentsSessionUsage</a></code>
- <code><a href="./src/resources/beta/sessions/sessions.ts">BetaManagedAgentsSessionUsageEvent</a></code>
- <code><a href="./src/resources/beta/sessions/sessions.ts">BetaManagedAgentsStartEvent</a></code>
- <code><a href="./src/resources/beta/sessions/sessions.ts">BetaManagedAgentsStartEventPreview</a></code>
- <code><a href="./src/resources/beta/sessions/sessions.ts">BetaManagedAgentsSystemContentBlock</a></code>
- <code><a href="./src/resources/beta/sessions/sessions.ts">BetaManagedAgentsSystemMessageEvent</a></code>
- <code><a href="./src/resources/beta/sessions/sessions.ts">BetaManagedAgentsUserToolResultEvent</a></code>

Methods:

- <code title="post /v1/sessions">client.beta.sessions.<a href="./src/resources/beta/sessions/sessions.ts">create</a>({ ...params }) -> BetaManagedAgentsSession</code>
- <code title="get /v1/sessions/{session_id}">client.beta.sessions.<a href="./src/resources/beta/sessions/sessions.ts">retrieve</a>(sessionID, { ...params }) -> BetaManagedAgentsSession</code>
- <code title="post /v1/sessions/{session_id}">client.beta.sessions.<a href="./src/resources/beta/sessions/sessions.ts">update</a>(sessionID, { ...params }) -> BetaManagedAgentsSession</code>
- <code title="get /v1/sessions">client.beta.sessions.<a href="./src/resources/beta/sessions/sessions.ts">list</a>({ ...params }) -> BetaManagedAgentsSessionsBidirectionalPageCursor</code>
- <code title="delete /v1/sessions/{session_id}">client.beta.sessions.<a href="./src/resources/beta/sessions/sessions.ts">delete</a>(sessionID, { ...params }) -> BetaManagedAgentsDeletedSession</code>
- <code title="post /v1/sessions/{session_id}/archive">client.beta.sessions.<a href="./src/resources/beta/sessions/sessions.ts">archive</a>(sessionID, { ...params }) -> BetaManagedAgentsSession</code>

### Events

Types:

- <code><a href="./src/resources/beta/sessions/events.ts">BetaManagedAgentsAgentAutoEvaluatedPermission</a></code>
- <code><a href="./src/resources/beta/sessions/events.ts">BetaManagedAgentsAgentAutoEvaluatedPermissionAllow</a></code>
- <code><a href="./src/resources/beta/sessions/events.ts">BetaManagedAgentsAgentAutoEvaluatedPermissionAsk</a></code>
- <code><a href="./src/resources/beta/sessions/events.ts">BetaManagedAgentsAgentAutoEvaluatedPermissionDeny</a></code>
- <code><a href="./src/resources/beta/sessions/events.ts">BetaManagedAgentsAgentCustomToolUseEvent</a></code>
- <code><a href="./src/resources/beta/sessions/events.ts">BetaManagedAgentsAgentEvaluatedPermission</a></code>
- <code><a href="./src/resources/beta/sessions/events.ts">BetaManagedAgentsAgentMCPToolResultEvent</a></code>
- <code><a href="./src/resources/beta/sessions/events.ts">BetaManagedAgentsAgentMCPToolUseEvent</a></code>
- <code><a href="./src/resources/beta/sessions/events.ts">BetaManagedAgentsAgentMessageEvent</a></code>
- <code><a href="./src/resources/beta/sessions/events.ts">BetaManagedAgentsAgentThinkingEvent</a></code>
- <code><a href="./src/resources/beta/sessions/events.ts">BetaManagedAgentsAgentThreadContextCompactedEvent</a></code>
- <code><a href="./src/resources/beta/sessions/events.ts">BetaManagedAgentsAgentThreadMessageReceivedEvent</a></code>
- <code><a href="./src/resources/beta/sessions/events.ts">BetaManagedAgentsAgentThreadMessageSentEvent</a></code>
- <code><a href="./src/resources/beta/sessions/events.ts">BetaManagedAgentsAgentToolEvaluation</a></code>
- <code><a href="./src/resources/beta/sessions/events.ts">BetaManagedAgentsAgentToolEvaluationAlwaysAllow</a></code>
- <code><a href="./src/resources/beta/sessions/events.ts">BetaManagedAgentsAgentToolEvaluationAlwaysAsk</a></code>
- <code><a href="./src/resources/beta/sessions/events.ts">BetaManagedAgentsAgentToolEvaluationAuto</a></code>
- <code><a href="./src/resources/beta/sessions/events.ts">BetaManagedAgentsAgentToolResultEvent</a></code>
- <code><a href="./src/resources/beta/sessions/events.ts">BetaManagedAgentsAgentToolUseEvent</a></code>
- <code><a href="./src/resources/beta/sessions/events.ts">BetaManagedAgentsBase64DocumentSource</a></code>
- <code><a href="./src/resources/beta/sessions/events.ts">BetaManagedAgentsBase64ImageSource</a></code>
- <code><a href="./src/resources/beta/sessions/events.ts">BetaManagedAgentsBillingErrorObject</a></code>
- <code><a href="./src/resources/beta/sessions/events.ts">BetaManagedAgentsCompactionLimitReachedErrorObject</a></code>
- <code><a href="./src/resources/beta/sessions/events.ts">BetaManagedAgentsCredentialHostUnreachableErrorObject</a></code>
- <code><a href="./src/resources/beta/sessions/events.ts">BetaManagedAgentsDocumentBlock</a></code>
- <code><a href="./src/resources/beta/sessions/events.ts">BetaManagedAgentsEventParams</a></code>
- <code><a href="./src/resources/beta/sessions/events.ts">BetaManagedAgentsFileDocumentSource</a></code>
- <code><a href="./src/resources/beta/sessions/events.ts">BetaManagedAgentsFileImageSource</a></code>
- <code><a href="./src/resources/beta/sessions/events.ts">BetaManagedAgentsFileNotFoundErrorObject</a></code>
- <code><a href="./src/resources/beta/sessions/events.ts">BetaManagedAgentsFileRubric</a></code>
- <code><a href="./src/resources/beta/sessions/events.ts">BetaManagedAgentsFileRubricParams</a></code>
- <code><a href="./src/resources/beta/sessions/events.ts">BetaManagedAgentsImageBlock</a></code>
- <code><a href="./src/resources/beta/sessions/events.ts">BetaManagedAgentsImageDimensionsTooLargeErrorObject</a></code>
- <code><a href="./src/resources/beta/sessions/events.ts">BetaManagedAgentsMaxWorkflowRunsWorkflowRunErrorObject</a></code>
- <code><a href="./src/resources/beta/sessions/events.ts">BetaManagedAgentsMCPAuthenticationFailedErrorObject</a></code>
- <code><a href="./src/resources/beta/sessions/events.ts">BetaManagedAgentsMCPConnectionFailedErrorObject</a></code>
- <code><a href="./src/resources/beta/sessions/events.ts">BetaManagedAgentsMediaDownloadFailedErrorObject</a></code>
- <code><a href="./src/resources/beta/sessions/events.ts">BetaManagedAgentsMediaProcessingFailedErrorObject</a></code>
- <code><a href="./src/resources/beta/sessions/events.ts">BetaManagedAgentsMediaRejectedErrorObject</a></code>
- <code><a href="./src/resources/beta/sessions/events.ts">BetaManagedAgentsModelOverloadedErrorObject</a></code>
- <code><a href="./src/resources/beta/sessions/events.ts">BetaManagedAgentsModelRateLimitedErrorObject</a></code>
- <code><a href="./src/resources/beta/sessions/events.ts">BetaManagedAgentsModelRequestFailedErrorObject</a></code>
- <code><a href="./src/resources/beta/sessions/events.ts">BetaManagedAgentsPlainTextDocumentSource</a></code>
- <code><a href="./src/resources/beta/sessions/events.ts">BetaManagedAgentsProgramWorkflowRunErrorObject</a></code>
- <code><a href="./src/resources/beta/sessions/events.ts">BetaManagedAgentsRedactedBlock</a></code>
- <code><a href="./src/resources/beta/sessions/events.ts">BetaManagedAgentsRepositoryAuthenticationErrorObject</a></code>
- <code><a href="./src/resources/beta/sessions/events.ts">BetaManagedAgentsRepositoryCheckoutErrorObject</a></code>
- <code><a href="./src/resources/beta/sessions/events.ts">BetaManagedAgentsRepositoryCloneErrorObject</a></code>
- <code><a href="./src/resources/beta/sessions/events.ts">BetaManagedAgentsRepositoryForbiddenErrorObject</a></code>
- <code><a href="./src/resources/beta/sessions/events.ts">BetaManagedAgentsRepositoryNotFoundErrorObject</a></code>
- <code><a href="./src/resources/beta/sessions/events.ts">BetaManagedAgentsRetryStatusExhausted</a></code>
- <code><a href="./src/resources/beta/sessions/events.ts">BetaManagedAgentsRetryStatusRetrying</a></code>
- <code><a href="./src/resources/beta/sessions/events.ts">BetaManagedAgentsRetryStatusTerminal</a></code>
- <code><a href="./src/resources/beta/sessions/events.ts">BetaManagedAgentsSearchResultBlock</a></code>
- <code><a href="./src/resources/beta/sessions/events.ts">BetaManagedAgentsSearchResultCitations</a></code>
- <code><a href="./src/resources/beta/sessions/events.ts">BetaManagedAgentsSearchResultContent</a></code>
- <code><a href="./src/resources/beta/sessions/events.ts">BetaManagedAgentsSendSessionEvents</a></code>
- <code><a href="./src/resources/beta/sessions/events.ts">BetaManagedAgentsSessionBudgetReached</a></code>
- <code><a href="./src/resources/beta/sessions/events.ts">BetaManagedAgentsSessionDeletedEvent</a></code>
- <code><a href="./src/resources/beta/sessions/events.ts">BetaManagedAgentsSessionEndTurn</a></code>
- <code><a href="./src/resources/beta/sessions/events.ts">BetaManagedAgentsSessionErrorEvent</a></code>
- <code><a href="./src/resources/beta/sessions/events.ts">BetaManagedAgentsSessionEvent</a></code>
- <code><a href="./src/resources/beta/sessions/events.ts">BetaManagedAgentsSessionEventType</a></code>
- <code><a href="./src/resources/beta/sessions/events.ts">BetaManagedAgentsSessionRefusal</a></code>
- <code><a href="./src/resources/beta/sessions/events.ts">BetaManagedAgentsSessionRefusalStopDetails</a></code>
- <code><a href="./src/resources/beta/sessions/events.ts">BetaManagedAgentsSessionRequiresAction</a></code>
- <code><a href="./src/resources/beta/sessions/events.ts">BetaManagedAgentsSessionRetriesExhausted</a></code>
- <code><a href="./src/resources/beta/sessions/events.ts">BetaManagedAgentsSessionStatusIdleEvent</a></code>
- <code><a href="./src/resources/beta/sessions/events.ts">BetaManagedAgentsSessionStatusRescheduledEvent</a></code>
- <code><a href="./src/resources/beta/sessions/events.ts">BetaManagedAgentsSessionStatusRunningEvent</a></code>
- <code><a href="./src/resources/beta/sessions/events.ts">BetaManagedAgentsSessionStatusTerminatedEvent</a></code>
- <code><a href="./src/resources/beta/sessions/events.ts">BetaManagedAgentsSessionThreadCreatedEvent</a></code>
- <code><a href="./src/resources/beta/sessions/events.ts">BetaManagedAgentsSessionThreadStatusIdleEvent</a></code>
- <code><a href="./src/resources/beta/sessions/events.ts">BetaManagedAgentsSessionThreadStatusRescheduledEvent</a></code>
- <code><a href="./src/resources/beta/sessions/events.ts">BetaManagedAgentsSessionThreadStatusRunningEvent</a></code>
- <code><a href="./src/resources/beta/sessions/events.ts">BetaManagedAgentsSessionThreadStatusTerminatedEvent</a></code>
- <code><a href="./src/resources/beta/sessions/events.ts">BetaManagedAgentsSessionUsageSnapshot</a></code>
- <code><a href="./src/resources/beta/sessions/events.ts">BetaManagedAgentsSpanModelRequestEndEvent</a></code>
- <code><a href="./src/resources/beta/sessions/events.ts">BetaManagedAgentsSpanModelRequestStartEvent</a></code>
- <code><a href="./src/resources/beta/sessions/events.ts">BetaManagedAgentsSpanModelUsage</a></code>
- <code><a href="./src/resources/beta/sessions/events.ts">BetaManagedAgentsSpanOutcomeEvaluationEndEvent</a></code>
- <code><a href="./src/resources/beta/sessions/events.ts">BetaManagedAgentsSpanOutcomeEvaluationOngoingEvent</a></code>
- <code><a href="./src/resources/beta/sessions/events.ts">BetaManagedAgentsSpanOutcomeEvaluationStartEvent</a></code>
- <code><a href="./src/resources/beta/sessions/events.ts">BetaManagedAgentsStreamSessionEvents</a></code>
- <code><a href="./src/resources/beta/sessions/events.ts">BetaManagedAgentsSystemMessageEventParams</a></code>
- <code><a href="./src/resources/beta/sessions/events.ts">BetaManagedAgentsTextBlock</a></code>
- <code><a href="./src/resources/beta/sessions/events.ts">BetaManagedAgentsTextRubric</a></code>
- <code><a href="./src/resources/beta/sessions/events.ts">BetaManagedAgentsTextRubricParams</a></code>
- <code><a href="./src/resources/beta/sessions/events.ts">BetaManagedAgentsThreadLimitWorkflowRunErrorObject</a></code>
- <code><a href="./src/resources/beta/sessions/events.ts">BetaManagedAgentsTimeoutWorkflowRunErrorObject</a></code>
- <code><a href="./src/resources/beta/sessions/events.ts">BetaManagedAgentsToolUseLimitReachedErrorObject</a></code>
- <code><a href="./src/resources/beta/sessions/events.ts">BetaManagedAgentsUnknownErrorObject</a></code>
- <code><a href="./src/resources/beta/sessions/events.ts">BetaManagedAgentsUnknownWorkflowRunErrorObject</a></code>
- <code><a href="./src/resources/beta/sessions/events.ts">BetaManagedAgentsURLDocumentSource</a></code>
- <code><a href="./src/resources/beta/sessions/events.ts">BetaManagedAgentsURLImageSource</a></code>
- <code><a href="./src/resources/beta/sessions/events.ts">BetaManagedAgentsUserCustomToolResultEvent</a></code>
- <code><a href="./src/resources/beta/sessions/events.ts">BetaManagedAgentsUserCustomToolResultEventParams</a></code>
- <code><a href="./src/resources/beta/sessions/events.ts">BetaManagedAgentsUserDefineOutcomeEvent</a></code>
- <code><a href="./src/resources/beta/sessions/events.ts">BetaManagedAgentsUserDefineOutcomeEventParams</a></code>
- <code><a href="./src/resources/beta/sessions/events.ts">BetaManagedAgentsUserInterruptEvent</a></code>
- <code><a href="./src/resources/beta/sessions/events.ts">BetaManagedAgentsUserInterruptEventParams</a></code>
- <code><a href="./src/resources/beta/sessions/events.ts">BetaManagedAgentsUserMessageEvent</a></code>
- <code><a href="./src/resources/beta/sessions/events.ts">BetaManagedAgentsUserMessageEventParams</a></code>
- <code><a href="./src/resources/beta/sessions/events.ts">BetaManagedAgentsUserToolConfirmationEvent</a></code>
- <code><a href="./src/resources/beta/sessions/events.ts">BetaManagedAgentsUserToolConfirmationEventParams</a></code>
- <code><a href="./src/resources/beta/sessions/events.ts">BetaManagedAgentsUserToolResultEventParams</a></code>
- <code><a href="./src/resources/beta/sessions/events.ts">BetaManagedAgentsWorkflowRunCreatedEvent</a></code>
- <code><a href="./src/resources/beta/sessions/events.ts">BetaManagedAgentsWorkflowRunErrorEvent</a></code>
- <code><a href="./src/resources/beta/sessions/events.ts">BetaManagedAgentsWorkflowRunErrorObject</a></code>
- <code><a href="./src/resources/beta/sessions/events.ts">BetaManagedAgentsWorkflowRunPhase</a></code>
- <code><a href="./src/resources/beta/sessions/events.ts">BetaManagedAgentsWorkflowRunPhaseEndedEvent</a></code>
- <code><a href="./src/resources/beta/sessions/events.ts">BetaManagedAgentsWorkflowRunPhaseStartedEvent</a></code>
- <code><a href="./src/resources/beta/sessions/events.ts">BetaManagedAgentsWorkflowRunResult</a></code>
- <code><a href="./src/resources/beta/sessions/events.ts">BetaManagedAgentsWorkflowRunResultCompleted</a></code>
- <code><a href="./src/resources/beta/sessions/events.ts">BetaManagedAgentsWorkflowRunResultErrorObject</a></code>
- <code><a href="./src/resources/beta/sessions/events.ts">BetaManagedAgentsWorkflowRunResultStopped</a></code>
- <code><a href="./src/resources/beta/sessions/events.ts">BetaManagedAgentsWorkflowRunStatusEndedEvent</a></code>
- <code><a href="./src/resources/beta/sessions/events.ts">BetaManagedAgentsWorkflowRunStatusIdleEvent</a></code>
- <code><a href="./src/resources/beta/sessions/events.ts">BetaManagedAgentsWorkflowRunStatusRunningEvent</a></code>
- <code><a href="./src/resources/beta/sessions/events.ts">BetaManagedAgentsUnknownError</a></code>
- <code><a href="./src/resources/beta/sessions/events.ts">BetaManagedAgentsModelOverloadedError</a></code>
- <code><a href="./src/resources/beta/sessions/events.ts">BetaManagedAgentsModelRateLimitedError</a></code>
- <code><a href="./src/resources/beta/sessions/events.ts">BetaManagedAgentsModelRequestFailedError</a></code>
- <code><a href="./src/resources/beta/sessions/events.ts">BetaManagedAgentsMCPConnectionFailedError</a></code>
- <code><a href="./src/resources/beta/sessions/events.ts">BetaManagedAgentsMCPAuthenticationFailedError</a></code>
- <code><a href="./src/resources/beta/sessions/events.ts">BetaManagedAgentsBillingError</a></code>
- <code><a href="./src/resources/beta/sessions/events.ts">BetaManagedAgentsToolUseLimitReachedError</a></code>
- <code><a href="./src/resources/beta/sessions/events.ts">BetaManagedAgentsCompactionLimitReachedError</a></code>
- <code><a href="./src/resources/beta/sessions/events.ts">BetaManagedAgentsCredentialHostUnreachableError</a></code>
- <code><a href="./src/resources/beta/sessions/events.ts">BetaManagedAgentsRepositoryAuthenticationError</a></code>
- <code><a href="./src/resources/beta/sessions/events.ts">BetaManagedAgentsRepositoryForbiddenError</a></code>
- <code><a href="./src/resources/beta/sessions/events.ts">BetaManagedAgentsRepositoryNotFoundError</a></code>
- <code><a href="./src/resources/beta/sessions/events.ts">BetaManagedAgentsRepositoryCheckoutError</a></code>
- <code><a href="./src/resources/beta/sessions/events.ts">BetaManagedAgentsRepositoryCloneError</a></code>
- <code><a href="./src/resources/beta/sessions/events.ts">BetaManagedAgentsWorkflowRunResultError</a></code>
- <code><a href="./src/resources/beta/sessions/events.ts">BetaManagedAgentsWorkflowRunError</a></code>
- <code><a href="./src/resources/beta/sessions/events.ts">BetaManagedAgentsTimeoutWorkflowRunError</a></code>
- <code><a href="./src/resources/beta/sessions/events.ts">BetaManagedAgentsProgramWorkflowRunError</a></code>
- <code><a href="./src/resources/beta/sessions/events.ts">BetaManagedAgentsUnknownWorkflowRunError</a></code>
- <code><a href="./src/resources/beta/sessions/events.ts">BetaManagedAgentsThreadLimitWorkflowRunError</a></code>
- <code><a href="./src/resources/beta/sessions/events.ts">BetaManagedAgentsMaxWorkflowRunsWorkflowRunError</a></code>

Methods:

- <code title="get /v1/sessions/{session_id}/events">client.beta.sessions.events.<a href="./src/resources/beta/sessions/events.ts">list</a>(sessionID, { ...params }) -> BetaManagedAgentsSessionEventsPageCursor</code>
- <code title="post /v1/sessions/{session_id}/events">client.beta.sessions.events.<a href="./src/resources/beta/sessions/events.ts">send</a>(sessionID, { ...params }) -> BetaManagedAgentsSendSessionEvents</code>
- <code title="get /v1/sessions/{session_id}/events/stream">client.beta.sessions.events.<a href="./src/resources/beta/sessions/events.ts">stream</a>(sessionID, { ...params }) -> BetaManagedAgentsStreamSessionEvents</code>

### Resources

Types:

- <code><a href="./src/resources/beta/sessions/resources.ts">BetaManagedAgentsDeleteSessionResource</a></code>
- <code><a href="./src/resources/beta/sessions/resources.ts">BetaManagedAgentsFileResource</a></code>
- <code><a href="./src/resources/beta/sessions/resources.ts">BetaManagedAgentsGitHubRepositoryResource</a></code>
- <code><a href="./src/resources/beta/sessions/resources.ts">BetaManagedAgentsMemoryStoreResource</a></code>
- <code><a href="./src/resources/beta/sessions/resources.ts">BetaManagedAgentsSessionResource</a></code>
- <code><a href="./src/resources/beta/sessions/resources.ts">ResourceRetrieveResponse</a></code>
- <code><a href="./src/resources/beta/sessions/resources.ts">ResourceUpdateResponse</a></code>

Methods:

- <code title="get /v1/sessions/{session_id}/resources/{resource_id}">client.beta.sessions.resources.<a href="./src/resources/beta/sessions/resources.ts">retrieve</a>(resourceID, { ...params }) -> ResourceRetrieveResponse</code>
- <code title="post /v1/sessions/{session_id}/resources/{resource_id}">client.beta.sessions.resources.<a href="./src/resources/beta/sessions/resources.ts">update</a>(resourceID, { ...params }) -> ResourceUpdateResponse</code>
- <code title="get /v1/sessions/{session_id}/resources">client.beta.sessions.resources.<a href="./src/resources/beta/sessions/resources.ts">list</a>(sessionID, { ...params }) -> BetaManagedAgentsSessionResourcesPageCursor</code>
- <code title="delete /v1/sessions/{session_id}/resources/{resource_id}">client.beta.sessions.resources.<a href="./src/resources/beta/sessions/resources.ts">delete</a>(resourceID, { ...params }) -> BetaManagedAgentsDeleteSessionResource</code>
- <code title="post /v1/sessions/{session_id}/resources">client.beta.sessions.resources.<a href="./src/resources/beta/sessions/resources.ts">add</a>(sessionID, { ...params }) -> BetaManagedAgentsFileResource</code>

### Threads

Types:

- <code><a href="./src/resources/beta/sessions/threads/threads.ts">BetaManagedAgentsInlineAgent</a></code>
- <code><a href="./src/resources/beta/sessions/threads/threads.ts">BetaManagedAgentsSessionThread</a></code>
- <code><a href="./src/resources/beta/sessions/threads/threads.ts">BetaManagedAgentsSessionThreadStats</a></code>
- <code><a href="./src/resources/beta/sessions/threads/threads.ts">BetaManagedAgentsSessionThreadStatus</a></code>
- <code><a href="./src/resources/beta/sessions/threads/threads.ts">BetaManagedAgentsSessionThreadUsage</a></code>
- <code><a href="./src/resources/beta/sessions/threads/threads.ts">BetaManagedAgentsStreamSessionThreadEvents</a></code>

Methods:

- <code title="get /v1/sessions/{session_id}/threads/{thread_id}">client.beta.sessions.threads.<a href="./src/resources/beta/sessions/threads/threads.ts">retrieve</a>(threadID, { ...params }) -> BetaManagedAgentsSessionThread</code>
- <code title="get /v1/sessions/{session_id}/threads">client.beta.sessions.threads.<a href="./src/resources/beta/sessions/threads/threads.ts">list</a>(sessionID, { ...params }) -> BetaManagedAgentsSessionThreadsPageCursor</code>
- <code title="post /v1/sessions/{session_id}/threads/{thread_id}/archive">client.beta.sessions.threads.<a href="./src/resources/beta/sessions/threads/threads.ts">archive</a>(threadID, { ...params }) -> BetaManagedAgentsSessionThread</code>

#### Events

Methods:

- <code title="get /v1/sessions/{session_id}/threads/{thread_id}/events">client.beta.sessions.threads.events.<a href="./src/resources/beta/sessions/threads/events.ts">list</a>(threadID, { ...params }) -> BetaManagedAgentsSessionEventsPageCursor</code>
- <code title="get /v1/sessions/{session_id}/threads/{thread_id}/stream">client.beta.sessions.threads.events.<a href="./src/resources/beta/sessions/threads/events.ts">stream</a>(threadID, { ...params }) -> BetaManagedAgentsStreamSessionThreadEvents</code>

## Deployments

Types:

- <code><a href="./src/resources/beta/deployments.ts">BetaManagedAgentsAgentArchivedDeploymentPausedReasonErrorObject</a></code>
- <code><a href="./src/resources/beta/deployments.ts">BetaManagedAgentsCronSchedule</a></code>
- <code><a href="./src/resources/beta/deployments.ts">BetaManagedAgentsCronScheduleParams</a></code>
- <code><a href="./src/resources/beta/deployments.ts">BetaManagedAgentsDeployment</a></code>
- <code><a href="./src/resources/beta/deployments.ts">BetaManagedAgentsDeploymentInitialEvent</a></code>
- <code><a href="./src/resources/beta/deployments.ts">BetaManagedAgentsDeploymentInitialEventParams</a></code>
- <code><a href="./src/resources/beta/deployments.ts">BetaManagedAgentsDeploymentPausedReason</a></code>
- <code><a href="./src/resources/beta/deployments.ts">BetaManagedAgentsDeploymentPausedReasonErrorObject</a></code>
- <code><a href="./src/resources/beta/deployments.ts">BetaManagedAgentsDeploymentStatus</a></code>
- <code><a href="./src/resources/beta/deployments.ts">BetaManagedAgentsDeploymentSystemMessageEvent</a></code>
- <code><a href="./src/resources/beta/deployments.ts">BetaManagedAgentsDeploymentUserDefineOutcomeEvent</a></code>
- <code><a href="./src/resources/beta/deployments.ts">BetaManagedAgentsDeploymentUserMessageEvent</a></code>
- <code><a href="./src/resources/beta/deployments.ts">BetaManagedAgentsEnvironmentArchivedDeploymentPausedReasonErrorObject</a></code>
- <code><a href="./src/resources/beta/deployments.ts">BetaManagedAgentsEnvironmentNotFoundDeploymentPausedReasonErrorObject</a></code>
- <code><a href="./src/resources/beta/deployments.ts">BetaManagedAgentsErrorDeploymentPausedReason</a></code>
- <code><a href="./src/resources/beta/deployments.ts">BetaManagedAgentsFileNotFoundDeploymentPausedReasonErrorObject</a></code>
- <code><a href="./src/resources/beta/deployments.ts">BetaManagedAgentsFileResourceConfig</a></code>
- <code><a href="./src/resources/beta/deployments.ts">BetaManagedAgentsGitHubRepositoryResourceConfig</a></code>
- <code><a href="./src/resources/beta/deployments.ts">BetaManagedAgentsManualDeploymentPausedReason</a></code>
- <code><a href="./src/resources/beta/deployments.ts">BetaManagedAgentsMCPEgressBlockedDeploymentPausedReasonErrorObject</a></code>
- <code><a href="./src/resources/beta/deployments.ts">BetaManagedAgentsMemoryStoreArchivedDeploymentPausedReasonErrorObject</a></code>
- <code><a href="./src/resources/beta/deployments.ts">BetaManagedAgentsMemoryStoreResourceConfig</a></code>
- <code><a href="./src/resources/beta/deployments.ts">BetaManagedAgentsOrganizationDisabledDeploymentPausedReasonErrorObject</a></code>
- <code><a href="./src/resources/beta/deployments.ts">BetaManagedAgentsSchedule</a></code>
- <code><a href="./src/resources/beta/deployments.ts">BetaManagedAgentsScheduleParams</a></code>
- <code><a href="./src/resources/beta/deployments.ts">BetaManagedAgentsSelfHostedResourcesUnsupportedDeploymentPausedReasonErrorObject</a></code>
- <code><a href="./src/resources/beta/deployments.ts">BetaManagedAgentsSessionResourceConfig</a></code>
- <code><a href="./src/resources/beta/deployments.ts">BetaManagedAgentsSessionResourceNotFoundDeploymentPausedReasonErrorObject</a></code>
- <code><a href="./src/resources/beta/deployments.ts">BetaManagedAgentsSkillNotFoundDeploymentPausedReasonErrorObject</a></code>
- <code><a href="./src/resources/beta/deployments.ts">BetaManagedAgentsUnknownDeploymentPausedReasonErrorObject</a></code>
- <code><a href="./src/resources/beta/deployments.ts">BetaManagedAgentsVaultArchivedDeploymentPausedReasonErrorObject</a></code>
- <code><a href="./src/resources/beta/deployments.ts">BetaManagedAgentsVaultNotFoundDeploymentPausedReasonErrorObject</a></code>
- <code><a href="./src/resources/beta/deployments.ts">BetaManagedAgentsWorkspaceArchivedDeploymentPausedReasonErrorObject</a></code>
- <code><a href="./src/resources/beta/deployments.ts">BetaManagedAgentsEnvironmentArchivedDeploymentPausedReasonError</a></code>
- <code><a href="./src/resources/beta/deployments.ts">BetaManagedAgentsAgentArchivedDeploymentPausedReasonError</a></code>
- <code><a href="./src/resources/beta/deployments.ts">BetaManagedAgentsEnvironmentNotFoundDeploymentPausedReasonError</a></code>
- <code><a href="./src/resources/beta/deployments.ts">BetaManagedAgentsSelfHostedResourcesUnsupportedDeploymentPausedReasonError</a></code>
- <code><a href="./src/resources/beta/deployments.ts">BetaManagedAgentsMCPEgressBlockedDeploymentPausedReasonError</a></code>
- <code><a href="./src/resources/beta/deployments.ts">BetaManagedAgentsVaultNotFoundDeploymentPausedReasonError</a></code>
- <code><a href="./src/resources/beta/deployments.ts">BetaManagedAgentsFileNotFoundDeploymentPausedReasonError</a></code>
- <code><a href="./src/resources/beta/deployments.ts">BetaManagedAgentsSessionResourceNotFoundDeploymentPausedReasonError</a></code>
- <code><a href="./src/resources/beta/deployments.ts">BetaManagedAgentsWorkspaceArchivedDeploymentPausedReasonError</a></code>
- <code><a href="./src/resources/beta/deployments.ts">BetaManagedAgentsOrganizationDisabledDeploymentPausedReasonError</a></code>
- <code><a href="./src/resources/beta/deployments.ts">BetaManagedAgentsMemoryStoreArchivedDeploymentPausedReasonError</a></code>
- <code><a href="./src/resources/beta/deployments.ts">BetaManagedAgentsSkillNotFoundDeploymentPausedReasonError</a></code>
- <code><a href="./src/resources/beta/deployments.ts">BetaManagedAgentsVaultArchivedDeploymentPausedReasonError</a></code>
- <code><a href="./src/resources/beta/deployments.ts">BetaManagedAgentsUnknownDeploymentPausedReasonError</a></code>
- <code><a href="./src/resources/beta/deployments.ts">BetaManagedAgentsDeploymentPausedReasonError</a></code>

Methods:

- <code title="post /v1/deployments">client.beta.deployments.<a href="./src/resources/beta/deployments.ts">create</a>({ ...params }) -> BetaManagedAgentsDeployment</code>
- <code title="get /v1/deployments/{deployment_id}">client.beta.deployments.<a href="./src/resources/beta/deployments.ts">retrieve</a>(deploymentID, { ...params }) -> BetaManagedAgentsDeployment</code>
- <code title="post /v1/deployments/{deployment_id}">client.beta.deployments.<a href="./src/resources/beta/deployments.ts">update</a>(deploymentID, { ...params }) -> BetaManagedAgentsDeployment</code>
- <code title="get /v1/deployments">client.beta.deployments.<a href="./src/resources/beta/deployments.ts">list</a>({ ...params }) -> BetaManagedAgentsDeploymentsPageCursor</code>
- <code title="post /v1/deployments/{deployment_id}/archive">client.beta.deployments.<a href="./src/resources/beta/deployments.ts">archive</a>(deploymentID, { ...params }) -> BetaManagedAgentsDeployment</code>
- <code title="post /v1/deployments/{deployment_id}/pause">client.beta.deployments.<a href="./src/resources/beta/deployments.ts">pause</a>(deploymentID, { ...params }) -> BetaManagedAgentsDeployment</code>
- <code title="post /v1/deployments/{deployment_id}/run">client.beta.deployments.<a href="./src/resources/beta/deployments.ts">run</a>(deploymentID, { ...params }) -> BetaManagedAgentsDeploymentRun</code>
- <code title="post /v1/deployments/{deployment_id}/unpause">client.beta.deployments.<a href="./src/resources/beta/deployments.ts">unpause</a>(deploymentID, { ...params }) -> BetaManagedAgentsDeployment</code>

## DeploymentRuns

Types:

- <code><a href="./src/resources/beta/deployment-runs.ts">BetaManagedAgentsAgentArchivedRunErrorObject</a></code>
- <code><a href="./src/resources/beta/deployment-runs.ts">BetaManagedAgentsDeploymentRun</a></code>
- <code><a href="./src/resources/beta/deployment-runs.ts">BetaManagedAgentsEnvironmentArchivedRunErrorObject</a></code>
- <code><a href="./src/resources/beta/deployment-runs.ts">BetaManagedAgentsEnvironmentNotFoundRunErrorObject</a></code>
- <code><a href="./src/resources/beta/deployment-runs.ts">BetaManagedAgentsFileNotFoundRunErrorObject</a></code>
- <code><a href="./src/resources/beta/deployment-runs.ts">BetaManagedAgentsManualTriggerContext</a></code>
- <code><a href="./src/resources/beta/deployment-runs.ts">BetaManagedAgentsMCPEgressBlockedRunErrorObject</a></code>
- <code><a href="./src/resources/beta/deployment-runs.ts">BetaManagedAgentsMemoryStoreArchivedRunErrorObject</a></code>
- <code><a href="./src/resources/beta/deployment-runs.ts">BetaManagedAgentsOrganizationDisabledRunErrorObject</a></code>
- <code><a href="./src/resources/beta/deployment-runs.ts">BetaManagedAgentsScheduleTriggerContext</a></code>
- <code><a href="./src/resources/beta/deployment-runs.ts">BetaManagedAgentsSelfHostedResourcesUnsupportedRunErrorObject</a></code>
- <code><a href="./src/resources/beta/deployment-runs.ts">BetaManagedAgentsSessionCreationRejectedRunErrorObject</a></code>
- <code><a href="./src/resources/beta/deployment-runs.ts">BetaManagedAgentsSessionRateLimitedRunErrorObject</a></code>
- <code><a href="./src/resources/beta/deployment-runs.ts">BetaManagedAgentsSessionResourceNotFoundRunErrorObject</a></code>
- <code><a href="./src/resources/beta/deployment-runs.ts">BetaManagedAgentsSkillNotFoundRunErrorObject</a></code>
- <code><a href="./src/resources/beta/deployment-runs.ts">BetaManagedAgentsTriggerContext</a></code>
- <code><a href="./src/resources/beta/deployment-runs.ts">BetaManagedAgentsTriggerType</a></code>
- <code><a href="./src/resources/beta/deployment-runs.ts">BetaManagedAgentsUnknownRunErrorObject</a></code>
- <code><a href="./src/resources/beta/deployment-runs.ts">BetaManagedAgentsVaultArchivedRunErrorObject</a></code>
- <code><a href="./src/resources/beta/deployment-runs.ts">BetaManagedAgentsVaultNotFoundRunErrorObject</a></code>
- <code><a href="./src/resources/beta/deployment-runs.ts">BetaManagedAgentsWorkspaceArchivedRunErrorObject</a></code>
- <code><a href="./src/resources/beta/deployment-runs.ts">BetaManagedAgentsEnvironmentArchivedRunError</a></code>
- <code><a href="./src/resources/beta/deployment-runs.ts">BetaManagedAgentsAgentArchivedRunError</a></code>
- <code><a href="./src/resources/beta/deployment-runs.ts">BetaManagedAgentsEnvironmentNotFoundRunError</a></code>
- <code><a href="./src/resources/beta/deployment-runs.ts">BetaManagedAgentsVaultNotFoundRunError</a></code>
- <code><a href="./src/resources/beta/deployment-runs.ts">BetaManagedAgentsVaultArchivedRunError</a></code>
- <code><a href="./src/resources/beta/deployment-runs.ts">BetaManagedAgentsFileNotFoundRunError</a></code>
- <code><a href="./src/resources/beta/deployment-runs.ts">BetaManagedAgentsMemoryStoreArchivedRunError</a></code>
- <code><a href="./src/resources/beta/deployment-runs.ts">BetaManagedAgentsSkillNotFoundRunError</a></code>
- <code><a href="./src/resources/beta/deployment-runs.ts">BetaManagedAgentsSessionResourceNotFoundRunError</a></code>
- <code><a href="./src/resources/beta/deployment-runs.ts">BetaManagedAgentsWorkspaceArchivedRunError</a></code>
- <code><a href="./src/resources/beta/deployment-runs.ts">BetaManagedAgentsOrganizationDisabledRunError</a></code>
- <code><a href="./src/resources/beta/deployment-runs.ts">BetaManagedAgentsSessionRateLimitedRunError</a></code>
- <code><a href="./src/resources/beta/deployment-runs.ts">BetaManagedAgentsSessionCreationRejectedRunError</a></code>
- <code><a href="./src/resources/beta/deployment-runs.ts">BetaManagedAgentsUnknownRunError</a></code>
- <code><a href="./src/resources/beta/deployment-runs.ts">BetaManagedAgentsSelfHostedResourcesUnsupportedRunError</a></code>
- <code><a href="./src/resources/beta/deployment-runs.ts">BetaManagedAgentsMCPEgressBlockedRunError</a></code>

Methods:

- <code title="get /v1/deployment_runs/{deployment_run_id}">client.beta.deploymentRuns.<a href="./src/resources/beta/deployment-runs.ts">retrieve</a>(deploymentRunID, { ...params }) -> BetaManagedAgentsDeploymentRun</code>
- <code title="get /v1/deployment_runs">client.beta.deploymentRuns.<a href="./src/resources/beta/deployment-runs.ts">list</a>({ ...params }) -> BetaManagedAgentsDeploymentRunsPageCursor</code>

## Vaults

Types:

- <code><a href="./src/resources/beta/vaults/vaults.ts">BetaManagedAgentsDeletedVault</a></code>
- <code><a href="./src/resources/beta/vaults/vaults.ts">BetaManagedAgentsVault</a></code>

Methods:

- <code title="post /v1/vaults">client.beta.vaults.<a href="./src/resources/beta/vaults/vaults.ts">create</a>({ ...params }) -> BetaManagedAgentsVault</code>
- <code title="get /v1/vaults/{vault_id}">client.beta.vaults.<a href="./src/resources/beta/vaults/vaults.ts">retrieve</a>(vaultID, { ...params }) -> BetaManagedAgentsVault</code>
- <code title="post /v1/vaults/{vault_id}">client.beta.vaults.<a href="./src/resources/beta/vaults/vaults.ts">update</a>(vaultID, { ...params }) -> BetaManagedAgentsVault</code>
- <code title="get /v1/vaults">client.beta.vaults.<a href="./src/resources/beta/vaults/vaults.ts">list</a>({ ...params }) -> BetaManagedAgentsVaultsPageCursor</code>
- <code title="delete /v1/vaults/{vault_id}">client.beta.vaults.<a href="./src/resources/beta/vaults/vaults.ts">delete</a>(vaultID, { ...params }) -> BetaManagedAgentsDeletedVault</code>
- <code title="post /v1/vaults/{vault_id}/archive">client.beta.vaults.<a href="./src/resources/beta/vaults/vaults.ts">archive</a>(vaultID, { ...params }) -> BetaManagedAgentsVault</code>

### Credentials

Types:

- <code><a href="./src/resources/beta/vaults/credentials.ts">BetaManagedAgentsCredential</a></code>
- <code><a href="./src/resources/beta/vaults/credentials.ts">BetaManagedAgentsCredentialNetworkingParams</a></code>
- <code><a href="./src/resources/beta/vaults/credentials.ts">BetaManagedAgentsCredentialValidation</a></code>
- <code><a href="./src/resources/beta/vaults/credentials.ts">BetaManagedAgentsCredentialValidationStatus</a></code>
- <code><a href="./src/resources/beta/vaults/credentials.ts">BetaManagedAgentsDeletedCredential</a></code>
- <code><a href="./src/resources/beta/vaults/credentials.ts">BetaManagedAgentsEnvironmentVariableAuthResponse</a></code>
- <code><a href="./src/resources/beta/vaults/credentials.ts">BetaManagedAgentsEnvironmentVariableCreateParams</a></code>
- <code><a href="./src/resources/beta/vaults/credentials.ts">BetaManagedAgentsEnvironmentVariableUpdateParams</a></code>
- <code><a href="./src/resources/beta/vaults/credentials.ts">BetaManagedAgentsInjectionLocationParams</a></code>
- <code><a href="./src/resources/beta/vaults/credentials.ts">BetaManagedAgentsInjectionLocationResponse</a></code>
- <code><a href="./src/resources/beta/vaults/credentials.ts">BetaManagedAgentsInjectionLocationUpdateParams</a></code>
- <code><a href="./src/resources/beta/vaults/credentials.ts">BetaManagedAgentsLimitedCredentialNetworkingParams</a></code>
- <code><a href="./src/resources/beta/vaults/credentials.ts">BetaManagedAgentsLimitedCredentialNetworkingResponse</a></code>
- <code><a href="./src/resources/beta/vaults/credentials.ts">BetaManagedAgentsMCPOAuthAuthResponse</a></code>
- <code><a href="./src/resources/beta/vaults/credentials.ts">BetaManagedAgentsMCPOAuthCreateParams</a></code>
- <code><a href="./src/resources/beta/vaults/credentials.ts">BetaManagedAgentsMCPOAuthRefreshParams</a></code>
- <code><a href="./src/resources/beta/vaults/credentials.ts">BetaManagedAgentsMCPOAuthRefreshResponse</a></code>
- <code><a href="./src/resources/beta/vaults/credentials.ts">BetaManagedAgentsMCPOAuthRefreshUpdateParams</a></code>
- <code><a href="./src/resources/beta/vaults/credentials.ts">BetaManagedAgentsMCPOAuthUpdateParams</a></code>
- <code><a href="./src/resources/beta/vaults/credentials.ts">BetaManagedAgentsMCPProbe</a></code>
- <code><a href="./src/resources/beta/vaults/credentials.ts">BetaManagedAgentsRefreshHTTPResponse</a></code>
- <code><a href="./src/resources/beta/vaults/credentials.ts">BetaManagedAgentsRefreshObject</a></code>
- <code><a href="./src/resources/beta/vaults/credentials.ts">BetaManagedAgentsStaticBearerAuthResponse</a></code>
- <code><a href="./src/resources/beta/vaults/credentials.ts">BetaManagedAgentsStaticBearerCreateParams</a></code>
- <code><a href="./src/resources/beta/vaults/credentials.ts">BetaManagedAgentsStaticBearerUpdateParams</a></code>
- <code><a href="./src/resources/beta/vaults/credentials.ts">BetaManagedAgentsTokenEndpointAuthBasicParam</a></code>
- <code><a href="./src/resources/beta/vaults/credentials.ts">BetaManagedAgentsTokenEndpointAuthBasicResponse</a></code>
- <code><a href="./src/resources/beta/vaults/credentials.ts">BetaManagedAgentsTokenEndpointAuthBasicUpdateParam</a></code>
- <code><a href="./src/resources/beta/vaults/credentials.ts">BetaManagedAgentsTokenEndpointAuthNoneParam</a></code>
- <code><a href="./src/resources/beta/vaults/credentials.ts">BetaManagedAgentsTokenEndpointAuthNoneResponse</a></code>
- <code><a href="./src/resources/beta/vaults/credentials.ts">BetaManagedAgentsTokenEndpointAuthPostParam</a></code>
- <code><a href="./src/resources/beta/vaults/credentials.ts">BetaManagedAgentsTokenEndpointAuthPostResponse</a></code>
- <code><a href="./src/resources/beta/vaults/credentials.ts">BetaManagedAgentsTokenEndpointAuthPostUpdateParam</a></code>
- <code><a href="./src/resources/beta/vaults/credentials.ts">BetaManagedAgentsUnrestrictedCredentialNetworkingParams</a></code>
- <code><a href="./src/resources/beta/vaults/credentials.ts">BetaManagedAgentsUnrestrictedCredentialNetworkingResponse</a></code>

Methods:

- <code title="post /v1/vaults/{vault_id}/credentials">client.beta.vaults.credentials.<a href="./src/resources/beta/vaults/credentials.ts">create</a>(vaultID, { ...params }) -> BetaManagedAgentsCredential</code>
- <code title="get /v1/vaults/{vault_id}/credentials/{credential_id}">client.beta.vaults.credentials.<a href="./src/resources/beta/vaults/credentials.ts">retrieve</a>(credentialID, { ...params }) -> BetaManagedAgentsCredential</code>
- <code title="post /v1/vaults/{vault_id}/credentials/{credential_id}">client.beta.vaults.credentials.<a href="./src/resources/beta/vaults/credentials.ts">update</a>(credentialID, { ...params }) -> BetaManagedAgentsCredential</code>
- <code title="get /v1/vaults/{vault_id}/credentials">client.beta.vaults.credentials.<a href="./src/resources/beta/vaults/credentials.ts">list</a>(vaultID, { ...params }) -> BetaManagedAgentsCredentialsPageCursor</code>
- <code title="delete /v1/vaults/{vault_id}/credentials/{credential_id}">client.beta.vaults.credentials.<a href="./src/resources/beta/vaults/credentials.ts">delete</a>(credentialID, { ...params }) -> BetaManagedAgentsDeletedCredential</code>
- <code title="post /v1/vaults/{vault_id}/credentials/{credential_id}/archive">client.beta.vaults.credentials.<a href="./src/resources/beta/vaults/credentials.ts">archive</a>(credentialID, { ...params }) -> BetaManagedAgentsCredential</code>
- <code title="post /v1/vaults/{vault_id}/credentials/{credential_id}/mcp_oauth_validate">client.beta.vaults.credentials.<a href="./src/resources/beta/vaults/credentials.ts">mcpOAuthValidate</a>(credentialID, { ...params }) -> BetaManagedAgentsCredentialValidation</code>

## MemoryStores

Types:

- <code><a href="./src/resources/beta/memory-stores/memory-stores.ts">BetaManagedAgentsDeletedMemoryStore</a></code>
- <code><a href="./src/resources/beta/memory-stores/memory-stores.ts">BetaManagedAgentsMemoryStore</a></code>

Methods:

- <code title="post /v1/memory_stores">client.beta.memoryStores.<a href="./src/resources/beta/memory-stores/memory-stores.ts">create</a>({ ...params }) -> BetaManagedAgentsMemoryStore</code>
- <code title="get /v1/memory_stores/{memory_store_id}">client.beta.memoryStores.<a href="./src/resources/beta/memory-stores/memory-stores.ts">retrieve</a>(memoryStoreID, { ...params }) -> BetaManagedAgentsMemoryStore</code>
- <code title="post /v1/memory_stores/{memory_store_id}">client.beta.memoryStores.<a href="./src/resources/beta/memory-stores/memory-stores.ts">update</a>(memoryStoreID, { ...params }) -> BetaManagedAgentsMemoryStore</code>
- <code title="get /v1/memory_stores">client.beta.memoryStores.<a href="./src/resources/beta/memory-stores/memory-stores.ts">list</a>({ ...params }) -> BetaManagedAgentsMemoryStoresPageCursor</code>
- <code title="delete /v1/memory_stores/{memory_store_id}">client.beta.memoryStores.<a href="./src/resources/beta/memory-stores/memory-stores.ts">delete</a>(memoryStoreID, { ...params }) -> BetaManagedAgentsDeletedMemoryStore</code>
- <code title="post /v1/memory_stores/{memory_store_id}/archive">client.beta.memoryStores.<a href="./src/resources/beta/memory-stores/memory-stores.ts">archive</a>(memoryStoreID, { ...params }) -> BetaManagedAgentsMemoryStore</code>

### Memories

Types:

- <code><a href="./src/resources/beta/memory-stores/memories.ts">BetaManagedAgentsConflictErrorObject</a></code>
- <code><a href="./src/resources/beta/memory-stores/memories.ts">BetaManagedAgentsContentSha256Precondition</a></code>
- <code><a href="./src/resources/beta/memory-stores/memories.ts">BetaManagedAgentsDeletedMemory</a></code>
- <code><a href="./src/resources/beta/memory-stores/memories.ts">BetaManagedAgentsErrorObject</a></code>
- <code><a href="./src/resources/beta/memory-stores/memories.ts">BetaManagedAgentsMemory</a></code>
- <code><a href="./src/resources/beta/memory-stores/memories.ts">BetaManagedAgentsMemoryListItem</a></code>
- <code><a href="./src/resources/beta/memory-stores/memories.ts">BetaManagedAgentsMemoryPathConflictErrorObject</a></code>
- <code><a href="./src/resources/beta/memory-stores/memories.ts">BetaManagedAgentsMemoryPreconditionFailedErrorObject</a></code>
- <code><a href="./src/resources/beta/memory-stores/memories.ts">BetaManagedAgentsMemoryPrefix</a></code>
- <code><a href="./src/resources/beta/memory-stores/memories.ts">BetaManagedAgentsMemoryView</a></code>
- <code><a href="./src/resources/beta/memory-stores/memories.ts">BetaManagedAgentsPrecondition</a></code>
- <code><a href="./src/resources/beta/memory-stores/memories.ts">BetaManagedAgentsMemoryPathConflictError</a></code>
- <code><a href="./src/resources/beta/memory-stores/memories.ts">BetaManagedAgentsMemoryPreconditionFailedError</a></code>
- <code><a href="./src/resources/beta/memory-stores/memories.ts">BetaManagedAgentsConflictError</a></code>
- <code><a href="./src/resources/beta/memory-stores/memories.ts">BetaManagedAgentsError</a></code>

Methods:

- <code title="post /v1/memory_stores/{memory_store_id}/memories">client.beta.memoryStores.memories.<a href="./src/resources/beta/memory-stores/memories.ts">create</a>(memoryStoreID, { ...params }) -> BetaManagedAgentsMemory</code>
- <code title="get /v1/memory_stores/{memory_store_id}/memories/{memory_id}">client.beta.memoryStores.memories.<a href="./src/resources/beta/memory-stores/memories.ts">retrieve</a>(memoryID, { ...params }) -> BetaManagedAgentsMemory</code>
- <code title="post /v1/memory_stores/{memory_store_id}/memories/{memory_id}">client.beta.memoryStores.memories.<a href="./src/resources/beta/memory-stores/memories.ts">update</a>(memoryID, { ...params }) -> BetaManagedAgentsMemory</code>
- <code title="get /v1/memory_stores/{memory_store_id}/memories">client.beta.memoryStores.memories.<a href="./src/resources/beta/memory-stores/memories.ts">list</a>(memoryStoreID, { ...params }) -> BetaManagedAgentsMemoryListItemsPageCursor</code>
- <code title="delete /v1/memory_stores/{memory_store_id}/memories/{memory_id}">client.beta.memoryStores.memories.<a href="./src/resources/beta/memory-stores/memories.ts">delete</a>(memoryID, { ...params }) -> BetaManagedAgentsDeletedMemory</code>

### MemoryVersions

Types:

- <code><a href="./src/resources/beta/memory-stores/memory-versions.ts">BetaManagedAgentsActor</a></code>
- <code><a href="./src/resources/beta/memory-stores/memory-versions.ts">BetaManagedAgentsAPIActor</a></code>
- <code><a href="./src/resources/beta/memory-stores/memory-versions.ts">BetaManagedAgentsMemoryVersion</a></code>
- <code><a href="./src/resources/beta/memory-stores/memory-versions.ts">BetaManagedAgentsMemoryVersionOperation</a></code>
- <code><a href="./src/resources/beta/memory-stores/memory-versions.ts">BetaManagedAgentsServiceAccountActor</a></code>
- <code><a href="./src/resources/beta/memory-stores/memory-versions.ts">BetaManagedAgentsSessionActor</a></code>
- <code><a href="./src/resources/beta/memory-stores/memory-versions.ts">BetaManagedAgentsUserActor</a></code>

Methods:

- <code title="get /v1/memory_stores/{memory_store_id}/memory_versions/{memory_version_id}">client.beta.memoryStores.memoryVersions.<a href="./src/resources/beta/memory-stores/memory-versions.ts">retrieve</a>(memoryVersionID, { ...params }) -> BetaManagedAgentsMemoryVersion</code>
- <code title="get /v1/memory_stores/{memory_store_id}/memory_versions">client.beta.memoryStores.memoryVersions.<a href="./src/resources/beta/memory-stores/memory-versions.ts">list</a>(memoryStoreID, { ...params }) -> BetaManagedAgentsMemoryVersionsPageCursor</code>
- <code title="post /v1/memory_stores/{memory_store_id}/memory_versions/{memory_version_id}/redact">client.beta.memoryStores.memoryVersions.<a href="./src/resources/beta/memory-stores/memory-versions.ts">redact</a>(memoryVersionID, { ...params }) -> BetaManagedAgentsMemoryVersion</code>

## Files

Types:

- <code><a href="./src/resources/beta/files.ts">BetaDeletedFile</a></code>
- <code><a href="./src/resources/beta/files.ts">BetaFileMetadata</a></code>
- <code><a href="./src/resources/beta/files.ts">BetaFileScope</a></code>

Methods:

- <code title="get /v1/files">client.beta.files.<a href="./src/resources/beta/files.ts">list</a>({ ...params }) -> BetaFileMetadataPageCursor</code>
- <code title="delete /v1/files/{file_id}">client.beta.files.<a href="./src/resources/beta/files.ts">delete</a>(fileID, { ...params }) -> BetaDeletedFile</code>
- <code title="get /v1/files/{file_id}/content">client.beta.files.<a href="./src/resources/beta/files.ts">download</a>(fileID, { ...params }) -> Response</code>
- <code title="get /v1/files/{file_id}">client.beta.files.<a href="./src/resources/beta/files.ts">retrieveMetadata</a>(fileID, { ...params }) -> BetaFileMetadata</code>
- <code title="post /v1/files">client.beta.files.<a href="./src/resources/beta/files.ts">upload</a>({ ...params }) -> BetaFileMetadata</code>

## Skills

Types:

- <code><a href="./src/resources/beta/skills/skills.ts">BetaDeletedSkill</a></code>
- <code><a href="./src/resources/beta/skills/skills.ts">BetaSkill</a></code>
- <code><a href="./src/resources/beta/skills/skills.ts">BetaSkillSource</a></code>

Methods:

- <code title="post /v1/skills">client.beta.skills.<a href="./src/resources/beta/skills/skills.ts">create</a>({ ...params }) -> BetaSkill</code>
- <code title="get /v1/skills/{skill_id}">client.beta.skills.<a href="./src/resources/beta/skills/skills.ts">retrieve</a>(skillID, { ...params }) -> BetaSkill</code>
- <code title="get /v1/skills">client.beta.skills.<a href="./src/resources/beta/skills/skills.ts">list</a>({ ...params }) -> BetaSkillsPageCursor</code>
- <code title="delete /v1/skills/{skill_id}">client.beta.skills.<a href="./src/resources/beta/skills/skills.ts">delete</a>(skillID, { ...params }) -> BetaDeletedSkill</code>

### Versions

Types:

- <code><a href="./src/resources/beta/skills/versions.ts">BetaDeletedSkillVersion</a></code>
- <code><a href="./src/resources/beta/skills/versions.ts">BetaSkillVersion</a></code>

Methods:

- <code title="post /v1/skills/{skill_id}/versions">client.beta.skills.versions.<a href="./src/resources/beta/skills/versions.ts">create</a>(skillID, { ...params }) -> BetaSkillVersion</code>
- <code title="get /v1/skills/{skill_id}/versions/{version}">client.beta.skills.versions.<a href="./src/resources/beta/skills/versions.ts">retrieve</a>(version, { ...params }) -> BetaSkillVersion</code>
- <code title="get /v1/skills/{skill_id}/versions">client.beta.skills.versions.<a href="./src/resources/beta/skills/versions.ts">list</a>(skillID, { ...params }) -> BetaSkillVersionsPageCursor</code>
- <code title="delete /v1/skills/{skill_id}/versions/{version}">client.beta.skills.versions.<a href="./src/resources/beta/skills/versions.ts">delete</a>(version, { ...params }) -> BetaDeletedSkillVersion</code>
- <code title="get /v1/skills/{skill_id}/versions/{version}/content">client.beta.skills.versions.<a href="./src/resources/beta/skills/versions.ts">download</a>(version, { ...params }) -> Response</code>

## Webhooks

Types:

- <code><a href="./src/resources/beta/webhooks.ts">BetaWebhookAgentArchivedEventData</a></code>
- <code><a href="./src/resources/beta/webhooks.ts">BetaWebhookAgentCreatedEventData</a></code>
- <code><a href="./src/resources/beta/webhooks.ts">BetaWebhookAgentDeletedEventData</a></code>
- <code><a href="./src/resources/beta/webhooks.ts">BetaWebhookAgentUpdatedEventData</a></code>
- <code><a href="./src/resources/beta/webhooks.ts">BetaWebhookDeploymentArchivedEventData</a></code>
- <code><a href="./src/resources/beta/webhooks.ts">BetaWebhookDeploymentCreatedEventData</a></code>
- <code><a href="./src/resources/beta/webhooks.ts">BetaWebhookDeploymentDeletedEventData</a></code>
- <code><a href="./src/resources/beta/webhooks.ts">BetaWebhookDeploymentPausedEventData</a></code>
- <code><a href="./src/resources/beta/webhooks.ts">BetaWebhookDeploymentRunFailedEventData</a></code>
- <code><a href="./src/resources/beta/webhooks.ts">BetaWebhookDeploymentRunStartedEventData</a></code>
- <code><a href="./src/resources/beta/webhooks.ts">BetaWebhookDeploymentRunSucceededEventData</a></code>
- <code><a href="./src/resources/beta/webhooks.ts">BetaWebhookDeploymentUnpausedEventData</a></code>
- <code><a href="./src/resources/beta/webhooks.ts">BetaWebhookDeploymentUpdatedEventData</a></code>
- <code><a href="./src/resources/beta/webhooks.ts">BetaWebhookEnvironmentArchivedEventData</a></code>
- <code><a href="./src/resources/beta/webhooks.ts">BetaWebhookEnvironmentCreatedEventData</a></code>
- <code><a href="./src/resources/beta/webhooks.ts">BetaWebhookEnvironmentDeletedEventData</a></code>
- <code><a href="./src/resources/beta/webhooks.ts">BetaWebhookEnvironmentUpdatedEventData</a></code>
- <code><a href="./src/resources/beta/webhooks.ts">BetaWebhookEvent</a></code>
- <code><a href="./src/resources/beta/webhooks.ts">BetaWebhookEventData</a></code>
- <code><a href="./src/resources/beta/webhooks.ts">BetaWebhookExternalKeyFailedEventData</a></code>
- <code><a href="./src/resources/beta/webhooks.ts">BetaWebhookExternalKeyRecoveredEventData</a></code>
- <code><a href="./src/resources/beta/webhooks.ts">BetaWebhookExternalStorageFailedEventData</a></code>
- <code><a href="./src/resources/beta/webhooks.ts">BetaWebhookExternalStorageRecoveredEventData</a></code>
- <code><a href="./src/resources/beta/webhooks.ts">BetaWebhookMemoryStoreArchivedEventData</a></code>
- <code><a href="./src/resources/beta/webhooks.ts">BetaWebhookMemoryStoreCreatedEventData</a></code>
- <code><a href="./src/resources/beta/webhooks.ts">BetaWebhookMemoryStoreDeletedEventData</a></code>
- <code><a href="./src/resources/beta/webhooks.ts">BetaWebhookSessionArchivedEventData</a></code>
- <code><a href="./src/resources/beta/webhooks.ts">BetaWebhookSessionBudgetReachedEventData</a></code>
- <code><a href="./src/resources/beta/webhooks.ts">BetaWebhookSessionCreatedEventData</a></code>
- <code><a href="./src/resources/beta/webhooks.ts">BetaWebhookSessionDeletedEventData</a></code>
- <code><a href="./src/resources/beta/webhooks.ts">BetaWebhookSessionIdledEventData</a></code>
- <code><a href="./src/resources/beta/webhooks.ts">BetaWebhookSessionOutcomeEvaluationEndedEventData</a></code>
- <code><a href="./src/resources/beta/webhooks.ts">BetaWebhookSessionPendingEventData</a></code>
- <code><a href="./src/resources/beta/webhooks.ts">BetaWebhookSessionRequiresActionEventData</a></code>
- <code><a href="./src/resources/beta/webhooks.ts">BetaWebhookSessionRunningEventData</a></code>
- <code><a href="./src/resources/beta/webhooks.ts">BetaWebhookSessionStatusIdledEventData</a></code>
- <code><a href="./src/resources/beta/webhooks.ts">BetaWebhookSessionStatusRescheduledEventData</a></code>
- <code><a href="./src/resources/beta/webhooks.ts">BetaWebhookSessionStatusRunStartedEventData</a></code>
- <code><a href="./src/resources/beta/webhooks.ts">BetaWebhookSessionStatusTerminatedEventData</a></code>
- <code><a href="./src/resources/beta/webhooks.ts">BetaWebhookSessionThreadCreatedEventData</a></code>
- <code><a href="./src/resources/beta/webhooks.ts">BetaWebhookSessionThreadIdledEventData</a></code>
- <code><a href="./src/resources/beta/webhooks.ts">BetaWebhookSessionThreadTerminatedEventData</a></code>
- <code><a href="./src/resources/beta/webhooks.ts">BetaWebhookSessionUpdatedEventData</a></code>
- <code><a href="./src/resources/beta/webhooks.ts">BetaWebhookUserProfileEnforcementActionOpenedEventData</a></code>
- <code><a href="./src/resources/beta/webhooks.ts">BetaWebhookUserProfileEnforcementActionResolvedEventData</a></code>
- <code><a href="./src/resources/beta/webhooks.ts">BetaWebhookUserProfileProgramStatusUpdatedEventData</a></code>
- <code><a href="./src/resources/beta/webhooks.ts">BetaWebhookVaultArchivedEventData</a></code>
- <code><a href="./src/resources/beta/webhooks.ts">BetaWebhookVaultCreatedEventData</a></code>
- <code><a href="./src/resources/beta/webhooks.ts">BetaWebhookVaultCredentialArchivedEventData</a></code>
- <code><a href="./src/resources/beta/webhooks.ts">BetaWebhookVaultCredentialCreatedEventData</a></code>
- <code><a href="./src/resources/beta/webhooks.ts">BetaWebhookVaultCredentialDeletedEventData</a></code>
- <code><a href="./src/resources/beta/webhooks.ts">BetaWebhookVaultCredentialRefreshFailedEventData</a></code>
- <code><a href="./src/resources/beta/webhooks.ts">BetaWebhookVaultDeletedEventData</a></code>
- <code><a href="./src/resources/beta/webhooks.ts">UnwrapWebhookEvent</a></code>

Methods:

- <code>client.beta.webhooks.<a href="./src/resources/beta/webhooks.ts">parseUnverified</a>(body) -> void</code>
- <code>client.beta.webhooks.<a href="./src/resources/beta/webhooks.ts">unwrap</a>(body) -> void</code>

## UserProfiles

Types:

- <code><a href="./src/resources/beta/user-profiles/user-profiles.ts">BetaDeletedUserProfile</a></code>
- <code><a href="./src/resources/beta/user-profiles/user-profiles.ts">BetaUserProfile</a></code>
- <code><a href="./src/resources/beta/user-profiles/user-profiles.ts">BetaUserProfileCyberProgram</a></code>
- <code><a href="./src/resources/beta/user-profiles/user-profiles.ts">BetaUserProfileCyberRequirements</a></code>
- <code><a href="./src/resources/beta/user-profiles/user-profiles.ts">BetaUserProfileCyberTier</a></code>
- <code><a href="./src/resources/beta/user-profiles/user-profiles.ts">BetaUserProfileEfsFeature</a></code>
- <code><a href="./src/resources/beta/user-profiles/user-profiles.ts">BetaUserProfileEfsProgram</a></code>
- <code><a href="./src/resources/beta/user-profiles/user-profiles.ts">BetaUserProfileEnforcementAction</a></code>
- <code><a href="./src/resources/beta/user-profiles/user-profiles.ts">BetaUserProfileEnforcementActionBan</a></code>
- <code><a href="./src/resources/beta/user-profiles/user-profiles.ts">BetaUserProfileEnforcementActionNextStep</a></code>
- <code><a href="./src/resources/beta/user-profiles/user-profiles.ts">BetaUserProfileEnforcementActionReason</a></code>
- <code><a href="./src/resources/beta/user-profiles/user-profiles.ts">BetaUserProfileEnforcementActionRestriction</a></code>
- <code><a href="./src/resources/beta/user-profiles/user-profiles.ts">BetaUserProfileEnforcementStatus</a></code>
- <code><a href="./src/resources/beta/user-profiles/user-profiles.ts">BetaUserProfileEnrollmentURL</a></code>
- <code><a href="./src/resources/beta/user-profiles/user-profiles.ts">BetaUserProfileExternalUserDetails</a></code>
- <code><a href="./src/resources/beta/user-profiles/user-profiles.ts">BetaUserProfileExternalUserDetailsParams</a></code>
- <code><a href="./src/resources/beta/user-profiles/user-profiles.ts">BetaUserProfilePolicyAttestation</a></code>
- <code><a href="./src/resources/beta/user-profiles/user-profiles.ts">BetaUserProfilePolicyAttestationDefinition</a></code>
- <code><a href="./src/resources/beta/user-profiles/user-profiles.ts">BetaUserProfilePolicyAttestationListMatch</a></code>
- <code><a href="./src/resources/beta/user-profiles/user-profiles.ts">BetaUserProfilePolicyAttestationParams</a></code>
- <code><a href="./src/resources/beta/user-profiles/user-profiles.ts">BetaUserProfilePolicyAttestationUnspecified</a></code>
- <code><a href="./src/resources/beta/user-profiles/user-profiles.ts">BetaUserProfileProgramStatus</a></code>
- <code><a href="./src/resources/beta/user-profiles/user-profiles.ts">BetaUserProfilePrograms</a></code>

Methods:

- <code title="post /v1/user_profiles">client.beta.userProfiles.<a href="./src/resources/beta/user-profiles/user-profiles.ts">create</a>({ ...params }) -> BetaUserProfile</code>
- <code title="get /v1/user_profiles/{user_profile_id}">client.beta.userProfiles.<a href="./src/resources/beta/user-profiles/user-profiles.ts">retrieve</a>(userProfileID, { ...params }) -> BetaUserProfile</code>
- <code title="post /v1/user_profiles/{user_profile_id}">client.beta.userProfiles.<a href="./src/resources/beta/user-profiles/user-profiles.ts">update</a>(userProfileID, { ...params }) -> BetaUserProfile</code>
- <code title="get /v1/user_profiles">client.beta.userProfiles.<a href="./src/resources/beta/user-profiles/user-profiles.ts">list</a>({ ...params }) -> BetaUserProfilesPageCursor</code>
- <code title="delete /v1/user_profiles/{user_profile_id}">client.beta.userProfiles.<a href="./src/resources/beta/user-profiles/user-profiles.ts">delete</a>(userProfileID, { ...params }) -> BetaDeletedUserProfile</code>
- <code title="post /v1/user_profiles/{user_profile_id}/enrollment_url">client.beta.userProfiles.<a href="./src/resources/beta/user-profiles/user-profiles.ts">createEnrollmentURL</a>(userProfileID, { ...params }) -> BetaUserProfileEnrollmentURL</code>

### ActionURLs

Types:

- <code><a href="./src/resources/beta/user-profiles/action-urls.ts">BetaUserProfileActionURL</a></code>
- <code><a href="./src/resources/beta/user-profiles/action-urls.ts">BetaUserProfileEnrollEndUserAction</a></code>

Methods:

- <code title="post /v1/user_profiles/{user_profile_id}/action_urls">client.beta.userProfiles.actionURLs.<a href="./src/resources/beta/user-profiles/action-urls.ts">create</a>(userProfileID, { ...params }) -> BetaUserProfileActionURL</code>

### EligibilityLists

Types:

- <code><a href="./src/resources/beta/user-profiles/eligibility-lists.ts">BetaEligibilityList</a></code>
- <code><a href="./src/resources/beta/user-profiles/eligibility-lists.ts">BetaEligibilityListFile</a></code>
- <code><a href="./src/resources/beta/user-profiles/eligibility-lists.ts">BetaEligibilityListFileRetiredErrorDetails</a></code>
- <code><a href="./src/resources/beta/user-profiles/eligibility-lists.ts">BetaEligibilityListNotFoundErrorDetails</a></code>
- <code><a href="./src/resources/beta/user-profiles/eligibility-lists.ts">BetaEligibilityListFileRetiredError</a></code>
- <code><a href="./src/resources/beta/user-profiles/eligibility-lists.ts">BetaEligibilityListNotFoundError</a></code>

Methods:

- <code title="get /v1/user_profiles/eligibility_lists/{eligibility_list_id}">client.beta.userProfiles.eligibilityLists.<a href="./src/resources/beta/user-profiles/eligibility-lists.ts">retrieve</a>(eligibilityListID, { ...params }) -> BetaEligibilityList</code>
- <code title="get /v1/user_profiles/eligibility_lists">client.beta.userProfiles.eligibilityLists.<a href="./src/resources/beta/user-profiles/eligibility-lists.ts">list</a>({ ...params }) -> BetaEligibilityListsPageCursor</code>
- <code title="get /v1/user_profiles/eligibility_lists/{eligibility_list_id}/content">client.beta.userProfiles.eligibilityLists.<a href="./src/resources/beta/user-profiles/eligibility-lists.ts">download</a>(eligibilityListID, { ...params }) -> Response</code>

### Providers

#### Google

##### DataControls

Types:

- <code><a href="./src/resources/beta/user-profiles/providers/google/data-controls.ts">BetaGoogleManagedBucketReference</a></code>
- <code><a href="./src/resources/beta/user-profiles/providers/google/data-controls.ts">BetaGoogleManagedCMEKControl</a></code>
- <code><a href="./src/resources/beta/user-profiles/providers/google/data-controls.ts">BetaGoogleManagedCMEKControlParams</a></code>
- <code><a href="./src/resources/beta/user-profiles/providers/google/data-controls.ts">BetaGoogleManagedCMEKDisabled</a></code>
- <code><a href="./src/resources/beta/user-profiles/providers/google/data-controls.ts">BetaGoogleManagedCMEKDisabledParams</a></code>
- <code><a href="./src/resources/beta/user-profiles/providers/google/data-controls.ts">BetaGoogleManagedCMEKEnabled</a></code>
- <code><a href="./src/resources/beta/user-profiles/providers/google/data-controls.ts">BetaGoogleManagedCMEKEnabledParams</a></code>
- <code><a href="./src/resources/beta/user-profiles/providers/google/data-controls.ts">BetaGoogleManagedCMEKRegionActive</a></code>
- <code><a href="./src/resources/beta/user-profiles/providers/google/data-controls.ts">BetaGoogleManagedCMEKRegionFailed</a></code>
- <code><a href="./src/resources/beta/user-profiles/providers/google/data-controls.ts">BetaGoogleManagedCMEKRegionNotConfigured</a></code>
- <code><a href="./src/resources/beta/user-profiles/providers/google/data-controls.ts">BetaGoogleManagedCMEKRegionPending</a></code>
- <code><a href="./src/resources/beta/user-profiles/providers/google/data-controls.ts">BetaGoogleManagedCMEKRegionStatus</a></code>
- <code><a href="./src/resources/beta/user-profiles/providers/google/data-controls.ts">BetaGoogleManagedCMEKRegionSuspended</a></code>
- <code><a href="./src/resources/beta/user-profiles/providers/google/data-controls.ts">BetaGoogleManagedDataControls</a></code>
- <code><a href="./src/resources/beta/user-profiles/providers/google/data-controls.ts">BetaGoogleManagedRetiredBucket</a></code>
- <code><a href="./src/resources/beta/user-profiles/providers/google/data-controls.ts">BetaGoogleManagedRetiredKey</a></code>
- <code><a href="./src/resources/beta/user-profiles/providers/google/data-controls.ts">BetaGoogleManagedStorageBucket</a></code>
- <code><a href="./src/resources/beta/user-profiles/providers/google/data-controls.ts">BetaGoogleManagedStorageControl</a></code>
- <code><a href="./src/resources/beta/user-profiles/providers/google/data-controls.ts">BetaGoogleManagedStorageControlParams</a></code>
- <code><a href="./src/resources/beta/user-profiles/providers/google/data-controls.ts">BetaGoogleManagedStorageDisabled</a></code>
- <code><a href="./src/resources/beta/user-profiles/providers/google/data-controls.ts">BetaGoogleManagedStorageDisabledParams</a></code>
- <code><a href="./src/resources/beta/user-profiles/providers/google/data-controls.ts">BetaGoogleManagedStorageEnabled</a></code>
- <code><a href="./src/resources/beta/user-profiles/providers/google/data-controls.ts">BetaGoogleManagedStorageEnabledParams</a></code>
- <code><a href="./src/resources/beta/user-profiles/providers/google/data-controls.ts">BetaGoogleManagedStorageFailedCheck</a></code>
- <code><a href="./src/resources/beta/user-profiles/providers/google/data-controls.ts">BetaGoogleManagedStorageRegionActive</a></code>
- <code><a href="./src/resources/beta/user-profiles/providers/google/data-controls.ts">BetaGoogleManagedStorageRegionFailed</a></code>
- <code><a href="./src/resources/beta/user-profiles/providers/google/data-controls.ts">BetaGoogleManagedStorageRegionNotConfigured</a></code>
- <code><a href="./src/resources/beta/user-profiles/providers/google/data-controls.ts">BetaGoogleManagedStorageRegionPending</a></code>
- <code><a href="./src/resources/beta/user-profiles/providers/google/data-controls.ts">BetaGoogleManagedStorageRegionStatus</a></code>
- <code><a href="./src/resources/beta/user-profiles/providers/google/data-controls.ts">BetaGoogleManagedStorageRegionSuspended</a></code>

Methods:

- <code title="get /v1/user_profiles/{user_profile_id}/providers/google/data_controls">client.beta.userProfiles.providers.google.dataControls.<a href="./src/resources/beta/user-profiles/providers/google/data-controls.ts">retrieve</a>(userProfileID, { ...params }) -> BetaGoogleManagedDataControls</code>
- <code title="post /v1/user_profiles/{user_profile_id}/providers/google/data_controls">client.beta.userProfiles.providers.google.dataControls.<a href="./src/resources/beta/user-profiles/providers/google/data-controls.ts">update</a>(userProfileID, { ...params }) -> BetaGoogleManagedDataControls</code>

## Dreams

Types:

- <code><a href="./src/resources/beta/dreams.ts">BetaDream</a></code>
- <code><a href="./src/resources/beta/dreams.ts">BetaDreamErrorObject</a></code>
- <code><a href="./src/resources/beta/dreams.ts">BetaDreamInput</a></code>
- <code><a href="./src/resources/beta/dreams.ts">BetaDreamMemoryStoreInput</a></code>
- <code><a href="./src/resources/beta/dreams.ts">BetaDreamMemoryStoreOutput</a></code>
- <code><a href="./src/resources/beta/dreams.ts">BetaDreamModelConfig</a></code>
- <code><a href="./src/resources/beta/dreams.ts">BetaDreamModelConfigParam</a></code>
- <code><a href="./src/resources/beta/dreams.ts">BetaDreamOutput</a></code>
- <code><a href="./src/resources/beta/dreams.ts">BetaDreamSessionsInput</a></code>
- <code><a href="./src/resources/beta/dreams.ts">BetaDreamStatus</a></code>
- <code><a href="./src/resources/beta/dreams.ts">BetaDreamUsage</a></code>
- <code><a href="./src/resources/beta/dreams.ts">BetaDreamingErrorObject</a></code>
- <code><a href="./src/resources/beta/dreams.ts">BetaOutputBehavior</a></code>
- <code><a href="./src/resources/beta/dreams.ts">BetaOutputBehaviorCreateNew</a></code>
- <code><a href="./src/resources/beta/dreams.ts">BetaOutputBehaviorUpdateExisting</a></code>
- <code><a href="./src/resources/beta/dreams.ts">BetaTargetStoreHeldErrorObject</a></code>
- <code><a href="./src/resources/beta/dreams.ts">BetaDreamError</a></code>
- <code><a href="./src/resources/beta/dreams.ts">BetaTargetStoreHeldError</a></code>
- <code><a href="./src/resources/beta/dreams.ts">BetaDreamingError</a></code>

Methods:

- <code title="post /v1/dreams">client.beta.dreams.<a href="./src/resources/beta/dreams.ts">create</a>({ ...params }) -> BetaDream</code>
- <code title="get /v1/dreams/{dream_id}">client.beta.dreams.<a href="./src/resources/beta/dreams.ts">retrieve</a>(dreamID, { ...params }) -> BetaDream</code>
- <code title="get /v1/dreams">client.beta.dreams.<a href="./src/resources/beta/dreams.ts">list</a>({ ...params }) -> BetaDreamsPageCursor</code>
- <code title="post /v1/dreams/{dream_id}/archive">client.beta.dreams.<a href="./src/resources/beta/dreams.ts">archive</a>(dreamID, { ...params }) -> BetaDream</code>
- <code title="post /v1/dreams/{dream_id}/cancel">client.beta.dreams.<a href="./src/resources/beta/dreams.ts">cancel</a>(dreamID, { ...params }) -> BetaDream</code>

## Tunnels

Types:

- <code><a href="./src/resources/beta/tunnels/tunnels.ts">BetaTunnel</a></code>
- <code><a href="./src/resources/beta/tunnels/tunnels.ts">BetaTunnelToken</a></code>

Methods:

- <code title="post /v1/tunnels">client.beta.tunnels.<a href="./src/resources/beta/tunnels/tunnels.ts">create</a>({ ...params }) -> BetaTunnel</code>
- <code title="get /v1/tunnels/{tunnel_id}">client.beta.tunnels.<a href="./src/resources/beta/tunnels/tunnels.ts">retrieve</a>(tunnelID, { ...params }) -> BetaTunnel</code>
- <code title="get /v1/tunnels">client.beta.tunnels.<a href="./src/resources/beta/tunnels/tunnels.ts">list</a>({ ...params }) -> BetaTunnelsPageCursor</code>
- <code title="post /v1/tunnels/{tunnel_id}/archive">client.beta.tunnels.<a href="./src/resources/beta/tunnels/tunnels.ts">archive</a>(tunnelID, { ...params }) -> BetaTunnel</code>
- <code title="post /v1/tunnels/{tunnel_id}/reveal_token">client.beta.tunnels.<a href="./src/resources/beta/tunnels/tunnels.ts">revealToken</a>(tunnelID, { ...params }) -> BetaTunnelToken</code>
- <code title="post /v1/tunnels/{tunnel_id}/rotate_token">client.beta.tunnels.<a href="./src/resources/beta/tunnels/tunnels.ts">rotateToken</a>(tunnelID, { ...params }) -> BetaTunnelToken</code>

### Certificates

Types:

- <code><a href="./src/resources/beta/tunnels/certificates.ts">BetaTunnelCertificate</a></code>

Methods:

- <code title="post /v1/tunnels/{tunnel_id}/certificates">client.beta.tunnels.certificates.<a href="./src/resources/beta/tunnels/certificates.ts">create</a>(tunnelID, { ...params }) -> BetaTunnelCertificate</code>
- <code title="get /v1/tunnels/{tunnel_id}/certificates/{certificate_id}">client.beta.tunnels.certificates.<a href="./src/resources/beta/tunnels/certificates.ts">retrieve</a>(certificateID, { ...params }) -> BetaTunnelCertificate</code>
- <code title="get /v1/tunnels/{tunnel_id}/certificates">client.beta.tunnels.certificates.<a href="./src/resources/beta/tunnels/certificates.ts">list</a>(tunnelID, { ...params }) -> BetaTunnelCertificatesPageCursor</code>
- <code title="post /v1/tunnels/{tunnel_id}/certificates/{certificate_id}/archive">client.beta.tunnels.certificates.<a href="./src/resources/beta/tunnels/certificates.ts">archive</a>(certificateID, { ...params }) -> BetaTunnelCertificate</code>

## Compliance

### Review

Types:

- <code><a href="./src/resources/beta/compliance/review/review.ts">BetaComplianceReviewOrder</a></code>

#### Cases

Types:

- <code><a href="./src/resources/beta/compliance/review/cases.ts">BetaComplianceReviewCase</a></code>
- <code><a href="./src/resources/beta/compliance/review/cases.ts">BetaComplianceReviewCaseCloseReason</a></code>
- <code><a href="./src/resources/beta/compliance/review/cases.ts">BetaComplianceReviewCaseClosed</a></code>
- <code><a href="./src/resources/beta/compliance/review/cases.ts">BetaComplianceReviewCaseOpen</a></code>
- <code><a href="./src/resources/beta/compliance/review/cases.ts">BetaComplianceReviewCaseOrderBy</a></code>
- <code><a href="./src/resources/beta/compliance/review/cases.ts">BetaComplianceReviewCaseStatus</a></code>
- <code><a href="./src/resources/beta/compliance/review/cases.ts">BetaComplianceReviewCaseStatusFilter</a></code>
- <code><a href="./src/resources/beta/compliance/review/cases.ts">BetaComplianceReviewDetermination</a></code>
- <code><a href="./src/resources/beta/compliance/review/cases.ts">BetaComplianceReviewPolicyCategory</a></code>
- <code><a href="./src/resources/beta/compliance/review/cases.ts">BetaComplianceReviewRefusalAction</a></code>
- <code><a href="./src/resources/beta/compliance/review/cases.ts">BetaComplianceReviewTranscript</a></code>
- <code><a href="./src/resources/beta/compliance/review/cases.ts">BetaComplianceReviewVerdictParam</a></code>
- <code><a href="./src/resources/beta/compliance/review/cases.ts">BetaComplianceReviewViolatedPolicyCategory</a></code>

Methods:

- <code title="get /v1/compliance/review/cases/{case_id}">client.beta.compliance.review.cases.<a href="./src/resources/beta/compliance/review/cases.ts">retrieve</a>(caseID, { ...params }) -> BetaComplianceReviewCase</code>
- <code title="get /v1/compliance/review/cases">client.beta.compliance.review.cases.<a href="./src/resources/beta/compliance/review/cases.ts">list</a>({ ...params }) -> BetaComplianceReviewCasesPageCursor</code>
- <code title="post /v1/compliance/review/cases/{case_id}/respond">client.beta.compliance.review.cases.<a href="./src/resources/beta/compliance/review/cases.ts">respond</a>(caseID, { ...params }) -> BetaComplianceReviewCase</code>

#### Notices

Types:

- <code><a href="./src/resources/beta/compliance/review/notices.ts">BetaComplianceReviewNotice</a></code>
- <code><a href="./src/resources/beta/compliance/review/notices.ts">BetaComplianceReviewNoticeKind</a></code>

Methods:

- <code title="get /v1/compliance/review/notices">client.beta.compliance.review.notices.<a href="./src/resources/beta/compliance/review/notices.ts">list</a>({ ...params }) -> BetaComplianceReviewNoticesPageCursor</code>

#### Items

Types:

- <code><a href="./src/resources/beta/compliance/review/items.ts">BetaComplianceReviewActor</a></code>
- <code><a href="./src/resources/beta/compliance/review/items.ts">BetaComplianceReviewAPIActor</a></code>
- <code><a href="./src/resources/beta/compliance/review/items.ts">BetaComplianceReviewContentNotCaptured</a></code>
- <code><a href="./src/resources/beta/compliance/review/items.ts">BetaComplianceReviewContentUnavailableReason</a></code>
- <code><a href="./src/resources/beta/compliance/review/items.ts">BetaComplianceReviewCreateMessageContent</a></code>
- <code><a href="./src/resources/beta/compliance/review/items.ts">BetaComplianceReviewItem</a></code>
- <code><a href="./src/resources/beta/compliance/review/items.ts">BetaComplianceReviewMessageDetails</a></code>
- <code><a href="./src/resources/beta/compliance/review/items.ts">BetaComplianceReviewSafeguardsReason</a></code>
- <code><a href="./src/resources/beta/compliance/review/items.ts">BetaComplianceReviewServiceAccountActor</a></code>
- <code><a href="./src/resources/beta/compliance/review/items.ts">BetaComplianceReviewStoredCopyUnavailable</a></code>
- <code><a href="./src/resources/beta/compliance/review/items.ts">BetaComplianceReviewUserActor</a></code>

Methods:

- <code title="get /v1/compliance/review/items/{item_id}">client.beta.compliance.review.items.<a href="./src/resources/beta/compliance/review/items.ts">retrieve</a>(itemID, { ...params }) -> BetaComplianceReviewItem</code>

## Organization

Types:

- <code><a href="./src/resources/beta/organization/organization.ts">BetaApprovalRequiredErrorDetails</a></code>
- <code><a href="./src/resources/beta/organization/organization.ts">BetaAuthorizationCheckUnavailableErrorDetails</a></code>
- <code><a href="./src/resources/beta/organization/organization.ts">BetaHumanReviewNotAvailableErrorDetails</a></code>
- <code><a href="./src/resources/beta/organization/organization.ts">BetaInvalidTagValueErrorDetails</a></code>
- <code><a href="./src/resources/beta/organization/organization.ts">BetaLegalAttestationRequiredErrorDetails</a></code>
- <code><a href="./src/resources/beta/organization/organization.ts">BetaOrganization</a></code>
- <code><a href="./src/resources/beta/organization/organization.ts">BetaOrganizationNotEligibleErrorDetails</a></code>
- <code><a href="./src/resources/beta/organization/organization.ts">BetaOrganizationRole</a></code>
- <code><a href="./src/resources/beta/organization/organization.ts">BetaReportPageTooLargeErrorDetails</a></code>
- <code><a href="./src/resources/beta/organization/organization.ts">BetaTooManyReportGroupsErrorDetails</a></code>
- <code><a href="./src/resources/beta/organization/organization.ts">BetaApprovalRequiredError</a></code>
- <code><a href="./src/resources/beta/organization/organization.ts">BetaHumanReviewNotAvailableError</a></code>
- <code><a href="./src/resources/beta/organization/organization.ts">BetaInvalidTagValueError</a></code>
- <code><a href="./src/resources/beta/organization/organization.ts">BetaLegalAttestationRequiredError</a></code>
- <code><a href="./src/resources/beta/organization/organization.ts">BetaOrganizationNotEligibleError</a></code>
- <code><a href="./src/resources/beta/organization/organization.ts">BetaReportPageTooLargeError</a></code>
- <code><a href="./src/resources/beta/organization/organization.ts">BetaTooManyReportGroupsError</a></code>
- <code><a href="./src/resources/beta/organization/organization.ts">BetaAuthorizationCheckUnavailableError</a></code>

Methods:

- <code title="get /v1/organizations/me">client.beta.organization.<a href="./src/resources/beta/organization/organization.ts">retrieve</a>() -> BetaOrganization</code>

### APIKeys

Types:

- <code><a href="./src/resources/beta/organization/api-keys.ts">BetaAPIKey</a></code>
- <code><a href="./src/resources/beta/organization/api-keys.ts">BetaAPIKeyCreatedBy</a></code>
- <code><a href="./src/resources/beta/organization/api-keys.ts">BetaAPIKeyOrganizationScope</a></code>
- <code><a href="./src/resources/beta/organization/api-keys.ts">BetaAPIKeyServiceAccountActor</a></code>
- <code><a href="./src/resources/beta/organization/api-keys.ts">BetaAPIKeyType</a></code>
- <code><a href="./src/resources/beta/organization/api-keys.ts">BetaAPIKeyUserActor</a></code>
- <code><a href="./src/resources/beta/organization/api-keys.ts">BetaAPIKeyWorkspaceScope</a></code>

Methods:

- <code title="get /v1/organizations/api_keys/{api_key_id}">client.beta.organization.apiKeys.<a href="./src/resources/beta/organization/api-keys.ts">retrieve</a>(apiKeyID) -> BetaAPIKey</code>
- <code title="post /v1/organizations/api_keys/{api_key_id}">client.beta.organization.apiKeys.<a href="./src/resources/beta/organization/api-keys.ts">update</a>(apiKeyID, { ...params }) -> BetaAPIKey</code>
- <code title="get /v1/organizations/api_keys">client.beta.organization.apiKeys.<a href="./src/resources/beta/organization/api-keys.ts">list</a>({ ...params }) -> BetaAPIKeysPage</code>

### ExternalKeys

Types:

- <code><a href="./src/resources/beta/organization/external-keys.ts">BetaAWSExternalKeyConfig</a></code>
- <code><a href="./src/resources/beta/organization/external-keys.ts">BetaAzureExternalKeyConfig</a></code>
- <code><a href="./src/resources/beta/organization/external-keys.ts">BetaAzureExternalKeyConfigParam</a></code>
- <code><a href="./src/resources/beta/organization/external-keys.ts">BetaExternalKey</a></code>
- <code><a href="./src/resources/beta/organization/external-keys.ts">BetaExternalKeyAttachedAttachment</a></code>
- <code><a href="./src/resources/beta/organization/external-keys.ts">BetaExternalKeyUnattachedAttachment</a></code>
- <code><a href="./src/resources/beta/organization/external-keys.ts">BetaGCPExternalKeyConfig</a></code>
- <code><a href="./src/resources/beta/organization/external-keys.ts">ExternalKeyDeleteResponse</a></code>
- <code><a href="./src/resources/beta/organization/external-keys.ts">ExternalKeyValidateResponse</a></code>

Methods:

- <code title="post /v1/organizations/external_keys">client.beta.organization.externalKeys.<a href="./src/resources/beta/organization/external-keys.ts">create</a>({ ...params }) -> BetaExternalKey</code>
- <code title="get /v1/organizations/external_keys/{external_key_id}">client.beta.organization.externalKeys.<a href="./src/resources/beta/organization/external-keys.ts">retrieve</a>(externalKeyID) -> BetaExternalKey</code>
- <code title="post /v1/organizations/external_keys/{external_key_id}">client.beta.organization.externalKeys.<a href="./src/resources/beta/organization/external-keys.ts">update</a>(externalKeyID, { ...params }) -> BetaExternalKey</code>
- <code title="get /v1/organizations/external_keys">client.beta.organization.externalKeys.<a href="./src/resources/beta/organization/external-keys.ts">list</a>({ ...params }) -> BetaExternalKeysPageCursor</code>
- <code title="delete /v1/organizations/external_keys/{external_key_id}">client.beta.organization.externalKeys.<a href="./src/resources/beta/organization/external-keys.ts">delete</a>(externalKeyID) -> ExternalKeyDeleteResponse</code>
- <code title="post /v1/organizations/external_keys/{external_key_id}/validate">client.beta.organization.externalKeys.<a href="./src/resources/beta/organization/external-keys.ts">validate</a>(externalKeyID) -> ExternalKeyValidateResponse</code>

### Federation

#### Issuers

Types:

- <code><a href="./src/resources/beta/organization/federation/issuers.ts">BetaFederationIssuer</a></code>
- <code><a href="./src/resources/beta/organization/federation/issuers.ts">BetaFederationIssuerPollStatus</a></code>
- <code><a href="./src/resources/beta/organization/federation/issuers.ts">BetaJWKSDiscovery</a></code>
- <code><a href="./src/resources/beta/organization/federation/issuers.ts">BetaJWKSExplicitURL</a></code>
- <code><a href="./src/resources/beta/organization/federation/issuers.ts">BetaJWKSInline</a></code>

Methods:

- <code title="post /v1/organizations/federation_issuers">client.beta.organization.federation.issuers.<a href="./src/resources/beta/organization/federation/issuers.ts">create</a>({ ...params }) -> BetaFederationIssuer</code>
- <code title="get /v1/organizations/federation_issuers/{federation_issuer_id}">client.beta.organization.federation.issuers.<a href="./src/resources/beta/organization/federation/issuers.ts">retrieve</a>(federationIssuerID, { ...params }) -> BetaFederationIssuer</code>
- <code title="post /v1/organizations/federation_issuers/{federation_issuer_id}">client.beta.organization.federation.issuers.<a href="./src/resources/beta/organization/federation/issuers.ts">update</a>(federationIssuerID, { ...params }) -> BetaFederationIssuer</code>
- <code title="get /v1/organizations/federation_issuers">client.beta.organization.federation.issuers.<a href="./src/resources/beta/organization/federation/issuers.ts">list</a>({ ...params }) -> BetaFederationIssuersPageCursor</code>
- <code title="post /v1/organizations/federation_issuers/{federation_issuer_id}/archive">client.beta.organization.federation.issuers.<a href="./src/resources/beta/organization/federation/issuers.ts">archive</a>(federationIssuerID, { ...params }) -> BetaFederationIssuer</code>

#### Rules

Types:

- <code><a href="./src/resources/beta/organization/federation/rules/rules.ts">BetaFederationRule</a></code>
- <code><a href="./src/resources/beta/organization/federation/rules/rules.ts">BetaFederationRuleMatch</a></code>
- <code><a href="./src/resources/beta/organization/federation/rules/rules.ts">BetaFederationRuleWorkspace</a></code>
- <code><a href="./src/resources/beta/organization/federation/rules/rules.ts">BetaServiceAccountTarget</a></code>

Methods:

- <code title="post /v1/organizations/federation_rules">client.beta.organization.federation.rules.<a href="./src/resources/beta/organization/federation/rules/rules.ts">create</a>({ ...params }) -> BetaFederationRule</code>
- <code title="get /v1/organizations/federation_rules/{federation_rule_id}">client.beta.organization.federation.rules.<a href="./src/resources/beta/organization/federation/rules/rules.ts">retrieve</a>(federationRuleID, { ...params }) -> BetaFederationRule</code>
- <code title="post /v1/organizations/federation_rules/{federation_rule_id}">client.beta.organization.federation.rules.<a href="./src/resources/beta/organization/federation/rules/rules.ts">update</a>(federationRuleID, { ...params }) -> BetaFederationRule</code>
- <code title="get /v1/organizations/federation_rules">client.beta.organization.federation.rules.<a href="./src/resources/beta/organization/federation/rules/rules.ts">list</a>({ ...params }) -> BetaFederationRulesPageCursor</code>
- <code title="post /v1/organizations/federation_rules/{federation_rule_id}/archive">client.beta.organization.federation.rules.<a href="./src/resources/beta/organization/federation/rules/rules.ts">archive</a>(federationRuleID, { ...params }) -> BetaFederationRule</code>

##### Workspaces

Types:

- <code><a href="./src/resources/beta/organization/federation/rules/workspaces.ts">WorkspaceRemoveResponse</a></code>

Methods:

- <code title="get /v1/organizations/federation_rules/{federation_rule_id}/workspaces">client.beta.organization.federation.rules.workspaces.<a href="./src/resources/beta/organization/federation/rules/workspaces.ts">list</a>(federationRuleID, { ...params }) -> BetaFederationRuleWorkspacesPageCursor</code>
- <code title="post /v1/organizations/federation_rules/{federation_rule_id}/workspaces">client.beta.organization.federation.rules.workspaces.<a href="./src/resources/beta/organization/federation/rules/workspaces.ts">add</a>(federationRuleID, { ...params }) -> BetaFederationRuleWorkspace</code>
- <code title="delete /v1/organizations/federation_rules/{federation_rule_id}/workspaces/{workspace_id}">client.beta.organization.federation.rules.workspaces.<a href="./src/resources/beta/organization/federation/rules/workspaces.ts">remove</a>(workspaceID, { ...params }) -> WorkspaceRemoveResponse</code>

### Invites

Types:

- <code><a href="./src/resources/beta/organization/invites.ts">BetaOrganizationInvite</a></code>
- <code><a href="./src/resources/beta/organization/invites.ts">InviteDeleteResponse</a></code>

Methods:

- <code title="post /v1/organizations/invites">client.beta.organization.invites.<a href="./src/resources/beta/organization/invites.ts">create</a>({ ...params }) -> BetaOrganizationInvite</code>
- <code title="get /v1/organizations/invites/{invite_id}">client.beta.organization.invites.<a href="./src/resources/beta/organization/invites.ts">retrieve</a>(inviteID) -> BetaOrganizationInvite</code>
- <code title="get /v1/organizations/invites">client.beta.organization.invites.<a href="./src/resources/beta/organization/invites.ts">list</a>({ ...params }) -> BetaOrganizationInvitesPage</code>
- <code title="delete /v1/organizations/invites/{invite_id}">client.beta.organization.invites.<a href="./src/resources/beta/organization/invites.ts">delete</a>(inviteID) -> InviteDeleteResponse</code>

### ServiceAccounts

Types:

- <code><a href="./src/resources/beta/organization/service-accounts/service-accounts.ts">BetaServiceAccount</a></code>
- <code><a href="./src/resources/beta/organization/service-accounts/service-accounts.ts">BetaServiceAccountWorkspaceMember</a></code>

Methods:

- <code title="post /v1/organizations/service_accounts">client.beta.organization.serviceAccounts.<a href="./src/resources/beta/organization/service-accounts/service-accounts.ts">create</a>({ ...params }) -> BetaServiceAccount</code>
- <code title="get /v1/organizations/service_accounts/{service_account_id}">client.beta.organization.serviceAccounts.<a href="./src/resources/beta/organization/service-accounts/service-accounts.ts">retrieve</a>(serviceAccountID, { ...params }) -> BetaServiceAccount</code>
- <code title="post /v1/organizations/service_accounts/{service_account_id}">client.beta.organization.serviceAccounts.<a href="./src/resources/beta/organization/service-accounts/service-accounts.ts">update</a>(serviceAccountID, { ...params }) -> BetaServiceAccount</code>
- <code title="get /v1/organizations/service_accounts">client.beta.organization.serviceAccounts.<a href="./src/resources/beta/organization/service-accounts/service-accounts.ts">list</a>({ ...params }) -> BetaServiceAccountsPageCursor</code>
- <code title="post /v1/organizations/service_accounts/{service_account_id}/archive">client.beta.organization.serviceAccounts.<a href="./src/resources/beta/organization/service-accounts/service-accounts.ts">archive</a>(serviceAccountID, { ...params }) -> BetaServiceAccount</code>

#### Workspaces

Types:

- <code><a href="./src/resources/beta/organization/service-accounts/workspaces.ts">WorkspaceRemoveResponse</a></code>

Methods:

- <code title="get /v1/organizations/service_accounts/{service_account_id}/workspaces">client.beta.organization.serviceAccounts.workspaces.<a href="./src/resources/beta/organization/service-accounts/workspaces.ts">list</a>(serviceAccountID, { ...params }) -> BetaServiceAccountWorkspaceMembersPageCursor</code>
- <code title="post /v1/organizations/service_accounts/{service_account_id}/workspaces">client.beta.organization.serviceAccounts.workspaces.<a href="./src/resources/beta/organization/service-accounts/workspaces.ts">add</a>(serviceAccountID, { ...params }) -> BetaServiceAccountWorkspaceMember</code>
- <code title="delete /v1/organizations/service_accounts/{service_account_id}/workspaces/{workspace_id}">client.beta.organization.serviceAccounts.workspaces.<a href="./src/resources/beta/organization/service-accounts/workspaces.ts">remove</a>(workspaceID, { ...params }) -> WorkspaceRemoveResponse</code>

### ExternalStorage

Types:

- <code><a href="./src/resources/beta/organization/external-storage.ts">BetaActiveExternalStorageStatus</a></code>
- <code><a href="./src/resources/beta/organization/external-storage.ts">BetaAvailableExternalStorageStatus</a></code>
- <code><a href="./src/resources/beta/organization/external-storage.ts">BetaAWSExternalStorageConfig</a></code>
- <code><a href="./src/resources/beta/organization/external-storage.ts">BetaAWSExternalStorageConfigParam</a></code>
- <code><a href="./src/resources/beta/organization/external-storage.ts">BetaDeletedExternalStorage</a></code>
- <code><a href="./src/resources/beta/organization/external-storage.ts">BetaDrainingExternalStorageStatus</a></code>
- <code><a href="./src/resources/beta/organization/external-storage.ts">BetaExternalStorage</a></code>
- <code><a href="./src/resources/beta/organization/external-storage.ts">BetaExternalStorageFailedCheck</a></code>
- <code><a href="./src/resources/beta/organization/external-storage.ts">BetaExternalStorageInUseErrorDetails</a></code>
- <code><a href="./src/resources/beta/organization/external-storage.ts">BetaExternalStorageInWorkspacePolicyErrorDetails</a></code>
- <code><a href="./src/resources/beta/organization/external-storage.ts">BetaExternalStorageNotAvailableErrorDetails</a></code>
- <code><a href="./src/resources/beta/organization/external-storage.ts">BetaGCPExternalStorageConfig</a></code>
- <code><a href="./src/resources/beta/organization/external-storage.ts">BetaGCPExternalStorageConfigParam</a></code>
- <code><a href="./src/resources/beta/organization/external-storage.ts">BetaGrantRequiredErrorDetails</a></code>
- <code><a href="./src/resources/beta/organization/external-storage.ts">BetaInvalidStorageARNErrorDetails</a></code>
- <code><a href="./src/resources/beta/organization/external-storage.ts">BetaPendingConfigurationExternalStorageStatus</a></code>
- <code><a href="./src/resources/beta/organization/external-storage.ts">BetaProviderNotAllowedErrorDetails</a></code>
- <code><a href="./src/resources/beta/organization/external-storage.ts">BetaStorageAlreadyRegisteredErrorDetails</a></code>
- <code><a href="./src/resources/beta/organization/external-storage.ts">BetaStorageAttachLimitReachedErrorDetails</a></code>
- <code><a href="./src/resources/beta/organization/external-storage.ts">BetaStorageCapacityReachedErrorDetails</a></code>
- <code><a href="./src/resources/beta/organization/external-storage.ts">BetaStorageChangedConcurrentlyErrorDetails</a></code>
- <code><a href="./src/resources/beta/organization/external-storage.ts">BetaStorageNotAttachableErrorDetails</a></code>
- <code><a href="./src/resources/beta/organization/external-storage.ts">BetaStorageProfileStillRequiredErrorDetails</a></code>
- <code><a href="./src/resources/beta/organization/external-storage.ts">BetaStorageVerificationFailedErrorDetails</a></code>
- <code><a href="./src/resources/beta/organization/external-storage.ts">BetaUnsupportedRegionErrorDetails</a></code>
- <code><a href="./src/resources/beta/organization/external-storage.ts">BetaExternalStorageInUseError</a></code>
- <code><a href="./src/resources/beta/organization/external-storage.ts">BetaExternalStorageInWorkspacePolicyError</a></code>
- <code><a href="./src/resources/beta/organization/external-storage.ts">BetaExternalStorageNotAvailableError</a></code>
- <code><a href="./src/resources/beta/organization/external-storage.ts">BetaGrantRequiredError</a></code>
- <code><a href="./src/resources/beta/organization/external-storage.ts">BetaInvalidStorageARNError</a></code>
- <code><a href="./src/resources/beta/organization/external-storage.ts">BetaProviderNotAllowedError</a></code>
- <code><a href="./src/resources/beta/organization/external-storage.ts">BetaStorageAttachLimitReachedError</a></code>
- <code><a href="./src/resources/beta/organization/external-storage.ts">BetaStorageCapacityReachedError</a></code>
- <code><a href="./src/resources/beta/organization/external-storage.ts">BetaStorageNotAttachableError</a></code>
- <code><a href="./src/resources/beta/organization/external-storage.ts">BetaStorageProfileStillRequiredError</a></code>
- <code><a href="./src/resources/beta/organization/external-storage.ts">BetaStorageVerificationFailedError</a></code>
- <code><a href="./src/resources/beta/organization/external-storage.ts">BetaUnsupportedRegionError</a></code>
- <code><a href="./src/resources/beta/organization/external-storage.ts">BetaStorageAlreadyRegisteredError</a></code>
- <code><a href="./src/resources/beta/organization/external-storage.ts">BetaStorageChangedConcurrentlyError</a></code>

Methods:

- <code title="post /v1/organizations/external_storage">client.beta.organization.externalStorage.<a href="./src/resources/beta/organization/external-storage.ts">create</a>({ ...params }) -> BetaExternalStorage</code>
- <code title="get /v1/organizations/external_storage/{external_storage_id}">client.beta.organization.externalStorage.<a href="./src/resources/beta/organization/external-storage.ts">retrieve</a>(externalStorageID, { ...params }) -> BetaExternalStorage</code>
- <code title="post /v1/organizations/external_storage/{external_storage_id}">client.beta.organization.externalStorage.<a href="./src/resources/beta/organization/external-storage.ts">update</a>(externalStorageID, { ...params }) -> BetaExternalStorage</code>
- <code title="get /v1/organizations/external_storage">client.beta.organization.externalStorage.<a href="./src/resources/beta/organization/external-storage.ts">list</a>({ ...params }) -> BetaExternalStoragesPageCursor</code>
- <code title="delete /v1/organizations/external_storage/{external_storage_id}">client.beta.organization.externalStorage.<a href="./src/resources/beta/organization/external-storage.ts">delete</a>(externalStorageID, { ...params }) -> BetaDeletedExternalStorage</code>
- <code title="post /v1/organizations/external_storage/{external_storage_id}/activate">client.beta.organization.externalStorage.<a href="./src/resources/beta/organization/external-storage.ts">activate</a>(externalStorageID, { ...params }) -> BetaExternalStorage</code>

### Providers

#### Google

##### Projects

###### DataControls

Types:

- <code><a href="./src/resources/beta/organization/providers/google/projects/data-controls.ts">BetaGoogleManagedProjectBucketReference</a></code>
- <code><a href="./src/resources/beta/organization/providers/google/projects/data-controls.ts">BetaGoogleManagedProjectCMEKControl</a></code>
- <code><a href="./src/resources/beta/organization/providers/google/projects/data-controls.ts">BetaGoogleManagedProjectCMEKControlParams</a></code>
- <code><a href="./src/resources/beta/organization/providers/google/projects/data-controls.ts">BetaGoogleManagedProjectCMEKDisabled</a></code>
- <code><a href="./src/resources/beta/organization/providers/google/projects/data-controls.ts">BetaGoogleManagedProjectCMEKDisabledParams</a></code>
- <code><a href="./src/resources/beta/organization/providers/google/projects/data-controls.ts">BetaGoogleManagedProjectCMEKEnabled</a></code>
- <code><a href="./src/resources/beta/organization/providers/google/projects/data-controls.ts">BetaGoogleManagedProjectCMEKEnabledParams</a></code>
- <code><a href="./src/resources/beta/organization/providers/google/projects/data-controls.ts">BetaGoogleManagedProjectCMEKRegionActive</a></code>
- <code><a href="./src/resources/beta/organization/providers/google/projects/data-controls.ts">BetaGoogleManagedProjectCMEKRegionFailed</a></code>
- <code><a href="./src/resources/beta/organization/providers/google/projects/data-controls.ts">BetaGoogleManagedProjectCMEKRegionNotConfigured</a></code>
- <code><a href="./src/resources/beta/organization/providers/google/projects/data-controls.ts">BetaGoogleManagedProjectCMEKRegionPending</a></code>
- <code><a href="./src/resources/beta/organization/providers/google/projects/data-controls.ts">BetaGoogleManagedProjectCMEKRegionStatus</a></code>
- <code><a href="./src/resources/beta/organization/providers/google/projects/data-controls.ts">BetaGoogleManagedProjectCMEKRegionSuspended</a></code>
- <code><a href="./src/resources/beta/organization/providers/google/projects/data-controls.ts">BetaGoogleManagedProjectDataControls</a></code>
- <code><a href="./src/resources/beta/organization/providers/google/projects/data-controls.ts">BetaGoogleManagedProjectEffectiveBucket</a></code>
- <code><a href="./src/resources/beta/organization/providers/google/projects/data-controls.ts">BetaGoogleManagedProjectRetiredBucket</a></code>
- <code><a href="./src/resources/beta/organization/providers/google/projects/data-controls.ts">BetaGoogleManagedProjectRetiredKey</a></code>
- <code><a href="./src/resources/beta/organization/providers/google/projects/data-controls.ts">BetaGoogleManagedProjectStorageBucket</a></code>
- <code><a href="./src/resources/beta/organization/providers/google/projects/data-controls.ts">BetaGoogleManagedProjectStorageControl</a></code>
- <code><a href="./src/resources/beta/organization/providers/google/projects/data-controls.ts">BetaGoogleManagedProjectStorageControlParams</a></code>
- <code><a href="./src/resources/beta/organization/providers/google/projects/data-controls.ts">BetaGoogleManagedProjectStorageDisabled</a></code>
- <code><a href="./src/resources/beta/organization/providers/google/projects/data-controls.ts">BetaGoogleManagedProjectStorageDisabledParams</a></code>
- <code><a href="./src/resources/beta/organization/providers/google/projects/data-controls.ts">BetaGoogleManagedProjectStorageEnabled</a></code>
- <code><a href="./src/resources/beta/organization/providers/google/projects/data-controls.ts">BetaGoogleManagedProjectStorageEnabledParams</a></code>
- <code><a href="./src/resources/beta/organization/providers/google/projects/data-controls.ts">BetaGoogleManagedProjectStorageFailedCheck</a></code>
- <code><a href="./src/resources/beta/organization/providers/google/projects/data-controls.ts">BetaGoogleManagedProjectStorageRegionActive</a></code>
- <code><a href="./src/resources/beta/organization/providers/google/projects/data-controls.ts">BetaGoogleManagedProjectStorageRegionFailed</a></code>
- <code><a href="./src/resources/beta/organization/providers/google/projects/data-controls.ts">BetaGoogleManagedProjectStorageRegionNotConfigured</a></code>
- <code><a href="./src/resources/beta/organization/providers/google/projects/data-controls.ts">BetaGoogleManagedProjectStorageRegionPending</a></code>
- <code><a href="./src/resources/beta/organization/providers/google/projects/data-controls.ts">BetaGoogleManagedProjectStorageRegionStatus</a></code>
- <code><a href="./src/resources/beta/organization/providers/google/projects/data-controls.ts">BetaGoogleManagedProjectStorageRegionSuspended</a></code>

Methods:

- <code title="get /v1/organizations/providers/google/projects/{project_number}/data_controls">client.beta.organization.providers.google.projects.dataControls.<a href="./src/resources/beta/organization/providers/google/projects/data-controls.ts">retrieve</a>(projectNumber, { ...params }) -> BetaGoogleManagedProjectDataControls</code>
- <code title="post /v1/organizations/providers/google/projects/{project_number}/data_controls">client.beta.organization.providers.google.projects.dataControls.<a href="./src/resources/beta/organization/providers/google/projects/data-controls.ts">update</a>(projectNumber, { ...params }) -> BetaGoogleManagedProjectDataControls</code>

### Users

Types:

- <code><a href="./src/resources/beta/organization/users.ts">BetaCannotSignOutManagedMemberErrorDetails</a></code>
- <code><a href="./src/resources/beta/organization/users.ts">BetaCannotSignOutMembershipAdminErrorDetails</a></code>
- <code><a href="./src/resources/beta/organization/users.ts">BetaCannotSignOutOwnerErrorDetails</a></code>
- <code><a href="./src/resources/beta/organization/users.ts">BetaCannotSignOutPrimaryOwnerErrorDetails</a></code>
- <code><a href="./src/resources/beta/organization/users.ts">BetaCannotSignOutPrivilegedMemberErrorDetails</a></code>
- <code><a href="./src/resources/beta/organization/users.ts">BetaCannotSignOutSelfErrorDetails</a></code>
- <code><a href="./src/resources/beta/organization/users.ts">BetaOrganizationUser</a></code>
- <code><a href="./src/resources/beta/organization/users.ts">UserRemoveResponse</a></code>
- <code><a href="./src/resources/beta/organization/users.ts">BetaCannotSignOutPrimaryOwnerError</a></code>
- <code><a href="./src/resources/beta/organization/users.ts">BetaCannotSignOutSelfError</a></code>
- <code><a href="./src/resources/beta/organization/users.ts">BetaCannotSignOutManagedMemberError</a></code>
- <code><a href="./src/resources/beta/organization/users.ts">BetaCannotSignOutMembershipAdminError</a></code>
- <code><a href="./src/resources/beta/organization/users.ts">BetaCannotSignOutOwnerError</a></code>
- <code><a href="./src/resources/beta/organization/users.ts">BetaCannotSignOutPrivilegedMemberError</a></code>

Methods:

- <code title="get /v1/organizations/users/{user_id}">client.beta.organization.users.<a href="./src/resources/beta/organization/users.ts">retrieve</a>(userID) -> BetaOrganizationUser</code>
- <code title="post /v1/organizations/users/{user_id}">client.beta.organization.users.<a href="./src/resources/beta/organization/users.ts">update</a>(userID, { ...params }) -> BetaOrganizationUser</code>
- <code title="get /v1/organizations/users">client.beta.organization.users.<a href="./src/resources/beta/organization/users.ts">list</a>({ ...params }) -> BetaOrganizationUsersPage</code>
- <code title="delete /v1/organizations/users/{user_id}">client.beta.organization.users.<a href="./src/resources/beta/organization/users.ts">remove</a>(userID) -> UserRemoveResponse</code>
- <code title="post /v1/organizations/users/{user_id}/sign_out">client.beta.organization.users.<a href="./src/resources/beta/organization/users.ts">signOut</a>(userID, { ...params }) -> BetaOrganizationUser</code>

### Workspaces

Types:

- <code><a href="./src/resources/beta/organization/workspaces/workspaces.ts">BetaAllowedInferenceGeo</a></code>
- <code><a href="./src/resources/beta/organization/workspaces/workspaces.ts">BetaAnthropicHumanReview</a></code>
- <code><a href="./src/resources/beta/organization/workspaces/workspaces.ts">BetaAnthropicHumanReviewParam</a></code>
- <code><a href="./src/resources/beta/organization/workspaces/workspaces.ts">BetaDataResidency</a></code>
- <code><a href="./src/resources/beta/organization/workspaces/workspaces.ts">BetaDataResidencyCreateConfig</a></code>
- <code><a href="./src/resources/beta/organization/workspaces/workspaces.ts">BetaDataResidencyUpdateConfig</a></code>
- <code><a href="./src/resources/beta/organization/workspaces/workspaces.ts">BetaExternalStorageMember</a></code>
- <code><a href="./src/resources/beta/organization/workspaces/workspaces.ts">BetaExternalStorageMemberParam</a></code>
- <code><a href="./src/resources/beta/organization/workspaces/workspaces.ts">BetaHumanReviewOnWithExternalStorageErrorDetails</a></code>
- <code><a href="./src/resources/beta/organization/workspaces/workspaces.ts">BetaInferenceDataPrivacy</a></code>
- <code><a href="./src/resources/beta/organization/workspaces/workspaces.ts">BetaInferenceDataPrivacyCreateParam</a></code>
- <code><a href="./src/resources/beta/organization/workspaces/workspaces.ts">BetaInferenceDataPrivacyUpdateParam</a></code>
- <code><a href="./src/resources/beta/organization/workspaces/workspaces.ts">BetaInternalStorage</a></code>
- <code><a href="./src/resources/beta/organization/workspaces/workspaces.ts">BetaInternalStorageParam</a></code>
- <code><a href="./src/resources/beta/organization/workspaces/workspaces.ts">BetaNoBillingWorkspaceRole</a></code>
- <code><a href="./src/resources/beta/organization/workspaces/workspaces.ts">BetaNoStorage</a></code>
- <code><a href="./src/resources/beta/organization/workspaces/workspaces.ts">BetaNoStorageParam</a></code>
- <code><a href="./src/resources/beta/organization/workspaces/workspaces.ts">BetaStorageMember</a></code>
- <code><a href="./src/resources/beta/organization/workspaces/workspaces.ts">BetaStorageMemberParam</a></code>
- <code><a href="./src/resources/beta/organization/workspaces/workspaces.ts">BetaTranscriptsStorageRequiredErrorDetails</a></code>
- <code><a href="./src/resources/beta/organization/workspaces/workspaces.ts">BetaWorkspace</a></code>
- <code><a href="./src/resources/beta/organization/workspaces/workspaces.ts">BetaWorkspaceChangedConcurrentlyErrorDetails</a></code>
- <code><a href="./src/resources/beta/organization/workspaces/workspaces.ts">BetaWorkspaceChangedConcurrentlyField</a></code>
- <code><a href="./src/resources/beta/organization/workspaces/workspaces.ts">BetaWorkspaceMember</a></code>
- <code><a href="./src/resources/beta/organization/workspaces/workspaces.ts">BetaWorkspaceRole</a></code>
- <code><a href="./src/resources/beta/organization/workspaces/workspaces.ts">BetaHumanReviewOnWithExternalStorageError</a></code>
- <code><a href="./src/resources/beta/organization/workspaces/workspaces.ts">BetaTranscriptsStorageRequiredError</a></code>
- <code><a href="./src/resources/beta/organization/workspaces/workspaces.ts">BetaWorkspaceChangedConcurrentlyError</a></code>

Methods:

- <code title="post /v1/organizations/workspaces">client.beta.organization.workspaces.<a href="./src/resources/beta/organization/workspaces/workspaces.ts">create</a>({ ...params }) -> BetaWorkspace</code>
- <code title="get /v1/organizations/workspaces/{workspace_id}">client.beta.organization.workspaces.<a href="./src/resources/beta/organization/workspaces/workspaces.ts">retrieve</a>(workspaceID, { ...params }) -> BetaWorkspace</code>
- <code title="post /v1/organizations/workspaces/{workspace_id}">client.beta.organization.workspaces.<a href="./src/resources/beta/organization/workspaces/workspaces.ts">update</a>(workspaceID, { ...params }) -> BetaWorkspace</code>
- <code title="get /v1/organizations/workspaces">client.beta.organization.workspaces.<a href="./src/resources/beta/organization/workspaces/workspaces.ts">list</a>({ ...params }) -> BetaWorkspacesPage</code>
- <code title="post /v1/organizations/workspaces/{workspace_id}/archive">client.beta.organization.workspaces.<a href="./src/resources/beta/organization/workspaces/workspaces.ts">archive</a>(workspaceID, { ...params }) -> BetaWorkspace</code>

#### RateLimits

Types:

- <code><a href="./src/resources/beta/organization/workspaces/rate-limits.ts">BetaWorkspaceRateLimit</a></code>
- <code><a href="./src/resources/beta/organization/workspaces/rate-limits.ts">BetaWorkspaceRateLimitOrganizationSource</a></code>
- <code><a href="./src/resources/beta/organization/workspaces/rate-limits.ts">BetaWorkspaceRateLimitType</a></code>
- <code><a href="./src/resources/beta/organization/workspaces/rate-limits.ts">BetaWorkspaceRateLimitUpdateValue</a></code>
- <code><a href="./src/resources/beta/organization/workspaces/rate-limits.ts">BetaWorkspaceRateLimitValue</a></code>
- <code><a href="./src/resources/beta/organization/workspaces/rate-limits.ts">BetaWorkspaceRateLimitWorkspaceSource</a></code>

Methods:

- <code title="post /v1/organizations/workspaces/{workspace_id}/rate_limits/{rate_limit_id}">client.beta.organization.workspaces.rateLimits.<a href="./src/resources/beta/organization/workspaces/rate-limits.ts">update</a>(rateLimitID, { ...params }) -> BetaWorkspaceRateLimit</code>
- <code title="get /v1/organizations/workspaces/{workspace_id}/rate_limits">client.beta.organization.workspaces.rateLimits.<a href="./src/resources/beta/organization/workspaces/rate-limits.ts">list</a>(workspaceID, { ...params }) -> BetaWorkspaceRateLimitsPageCursor</code>

#### Members

Types:

- <code><a href="./src/resources/beta/organization/workspaces/members.ts">MemberRemoveResponse</a></code>

Methods:

- <code title="get /v1/organizations/workspaces/{workspace_id}/members/{user_id}">client.beta.organization.workspaces.members.<a href="./src/resources/beta/organization/workspaces/members.ts">retrieve</a>(userID, { ...params }) -> BetaWorkspaceMember</code>
- <code title="post /v1/organizations/workspaces/{workspace_id}/members/{user_id}">client.beta.organization.workspaces.members.<a href="./src/resources/beta/organization/workspaces/members.ts">update</a>(userID, { ...params }) -> BetaWorkspaceMember</code>
- <code title="get /v1/organizations/workspaces/{workspace_id}/members">client.beta.organization.workspaces.members.<a href="./src/resources/beta/organization/workspaces/members.ts">list</a>(workspaceID, { ...params }) -> BetaWorkspaceMembersPage</code>
- <code title="post /v1/organizations/workspaces/{workspace_id}/members">client.beta.organization.workspaces.members.<a href="./src/resources/beta/organization/workspaces/members.ts">add</a>(workspaceID, { ...params }) -> BetaWorkspaceMember</code>
- <code title="delete /v1/organizations/workspaces/{workspace_id}/members/{user_id}">client.beta.organization.workspaces.members.<a href="./src/resources/beta/organization/workspaces/members.ts">remove</a>(userID, { ...params }) -> MemberRemoveResponse</code>

#### ServiceAccounts

Types:

- <code><a href="./src/resources/beta/organization/workspaces/service-accounts.ts">ServiceAccountRemoveResponse</a></code>

Methods:

- <code title="get /v1/organizations/workspaces/{workspace_id}/service_accounts/{service_account_id}">client.beta.organization.workspaces.serviceAccounts.<a href="./src/resources/beta/organization/workspaces/service-accounts.ts">retrieve</a>(serviceAccountID, { ...params }) -> BetaServiceAccountWorkspaceMember</code>
- <code title="post /v1/organizations/workspaces/{workspace_id}/service_accounts/{service_account_id}">client.beta.organization.workspaces.serviceAccounts.<a href="./src/resources/beta/organization/workspaces/service-accounts.ts">update</a>(serviceAccountID, { ...params }) -> BetaServiceAccountWorkspaceMember</code>
- <code title="get /v1/organizations/workspaces/{workspace_id}/service_accounts">client.beta.organization.workspaces.serviceAccounts.<a href="./src/resources/beta/organization/workspaces/service-accounts.ts">list</a>(workspaceID, { ...params }) -> BetaServiceAccountWorkspaceMembersPageCursor</code>
- <code title="post /v1/organizations/workspaces/{workspace_id}/service_accounts">client.beta.organization.workspaces.serviceAccounts.<a href="./src/resources/beta/organization/workspaces/service-accounts.ts">add</a>(workspaceID, { ...params }) -> BetaServiceAccountWorkspaceMember</code>
- <code title="delete /v1/organizations/workspaces/{workspace_id}/service_accounts/{service_account_id}">client.beta.organization.workspaces.serviceAccounts.<a href="./src/resources/beta/organization/workspaces/service-accounts.ts">remove</a>(serviceAccountID, { ...params }) -> ServiceAccountRemoveResponse</code>

### RateLimits

Types:

- <code><a href="./src/resources/beta/organization/rate-limits.ts">BetaOrganizationRateLimit</a></code>
- <code><a href="./src/resources/beta/organization/rate-limits.ts">BetaOrganizationRateLimitBatchGroup</a></code>
- <code><a href="./src/resources/beta/organization/rate-limits.ts">BetaOrganizationRateLimitFilesGroup</a></code>
- <code><a href="./src/resources/beta/organization/rate-limits.ts">BetaOrganizationRateLimitModelGroup</a></code>
- <code><a href="./src/resources/beta/organization/rate-limits.ts">BetaOrganizationRateLimitSkillsGroup</a></code>
- <code><a href="./src/resources/beta/organization/rate-limits.ts">BetaOrganizationRateLimitTokenCountGroup</a></code>
- <code><a href="./src/resources/beta/organization/rate-limits.ts">BetaOrganizationRateLimitValue</a></code>
- <code><a href="./src/resources/beta/organization/rate-limits.ts">BetaOrganizationRateLimitWebSearchGroup</a></code>

Methods:

- <code title="get /v1/organizations/rate_limits">client.beta.organization.rateLimits.<a href="./src/resources/beta/organization/rate-limits.ts">list</a>({ ...params }) -> BetaOrganizationRateLimitsPageCursor</code>

### ComplianceSettings

Types:

- <code><a href="./src/resources/beta/organization/compliance-settings.ts">BetaAccessTransparency</a></code>
- <code><a href="./src/resources/beta/organization/compliance-settings.ts">BetaComplianceSettings</a></code>
- <code><a href="./src/resources/beta/organization/compliance-settings.ts">BetaComplianceSettingsState</a></code>
- <code><a href="./src/resources/beta/organization/compliance-settings.ts">BetaComplianceSettingsStateDisabled</a></code>
- <code><a href="./src/resources/beta/organization/compliance-settings.ts">BetaComplianceSettingsStateDisabledParam</a></code>
- <code><a href="./src/resources/beta/organization/compliance-settings.ts">BetaComplianceSettingsStateEnabled</a></code>
- <code><a href="./src/resources/beta/organization/compliance-settings.ts">BetaComplianceSettingsStateEnabledParam</a></code>
- <code><a href="./src/resources/beta/organization/compliance-settings.ts">BetaComplianceSettingsStateParam</a></code>

Methods:

- <code title="get /v1/organizations/compliance_settings">client.beta.organization.complianceSettings.<a href="./src/resources/beta/organization/compliance-settings.ts">retrieve</a>({ ...params }) -> BetaComplianceSettings</code>
- <code title="post /v1/organizations/compliance_settings">client.beta.organization.complianceSettings.<a href="./src/resources/beta/organization/compliance-settings.ts">update</a>({ ...params }) -> BetaComplianceSettings</code>

### IPAllowlist

Types:

- <code><a href="./src/resources/beta/organization/ip-allowlist.ts">BetaIPAllowlist</a></code>
- <code><a href="./src/resources/beta/organization/ip-allowlist.ts">BetaIPAllowlistAdminAccess</a></code>
- <code><a href="./src/resources/beta/organization/ip-allowlist.ts">BetaIPAllowlistAdminAccessAnyAddress</a></code>
- <code><a href="./src/resources/beta/organization/ip-allowlist.ts">BetaIPAllowlistAdminAccessListedAddressesOnly</a></code>
- <code><a href="./src/resources/beta/organization/ip-allowlist.ts">BetaIPAllowlistBusyErrorDetails</a></code>
- <code><a href="./src/resources/beta/organization/ip-allowlist.ts">BetaIPAllowlistCannotRemoveLastRangeErrorDetails</a></code>
- <code><a href="./src/resources/beta/organization/ip-allowlist.ts">BetaIPAllowlistChangesDisabledErrorDetails</a></code>
- <code><a href="./src/resources/beta/organization/ip-allowlist.ts">BetaIPAllowlistDuplicateRangeErrorDetails</a></code>
- <code><a href="./src/resources/beta/organization/ip-allowlist.ts">BetaIPAllowlistEnforcement</a></code>
- <code><a href="./src/resources/beta/organization/ip-allowlist.ts">BetaIPAllowlistEnforcementDisabled</a></code>
- <code><a href="./src/resources/beta/organization/ip-allowlist.ts">BetaIPAllowlistEnforcementEnabled</a></code>
- <code><a href="./src/resources/beta/organization/ip-allowlist.ts">BetaIPAllowlistRangeTooBroadErrorDetails</a></code>
- <code><a href="./src/resources/beta/organization/ip-allowlist.ts">BetaIPAllowlistTooManyChangesErrorDetails</a></code>
- <code><a href="./src/resources/beta/organization/ip-allowlist.ts">BetaIPAllowlistTooManyRangesErrorDetails</a></code>
- <code><a href="./src/resources/beta/organization/ip-allowlist.ts">BetaIPAllowlistVersionMismatchErrorDetails</a></code>
- <code><a href="./src/resources/beta/organization/ip-allowlist.ts">BetaIPAllowlistWouldLockOutErrorDetails</a></code>
- <code><a href="./src/resources/beta/organization/ip-allowlist.ts">BetaIPAllowlistCannotRemoveLastRangeError</a></code>
- <code><a href="./src/resources/beta/organization/ip-allowlist.ts">BetaIPAllowlistDuplicateRangeError</a></code>
- <code><a href="./src/resources/beta/organization/ip-allowlist.ts">BetaIPAllowlistRangeTooBroadError</a></code>
- <code><a href="./src/resources/beta/organization/ip-allowlist.ts">BetaIPAllowlistTooManyChangesError</a></code>
- <code><a href="./src/resources/beta/organization/ip-allowlist.ts">BetaIPAllowlistTooManyRangesError</a></code>
- <code><a href="./src/resources/beta/organization/ip-allowlist.ts">BetaIPAllowlistWouldLockOutError</a></code>
- <code><a href="./src/resources/beta/organization/ip-allowlist.ts">BetaIPAllowlistChangesDisabledError</a></code>
- <code><a href="./src/resources/beta/organization/ip-allowlist.ts">BetaIPAllowlistBusyError</a></code>
- <code><a href="./src/resources/beta/organization/ip-allowlist.ts">BetaIPAllowlistVersionMismatchError</a></code>

Methods:

- <code title="get /v1/organizations/ip_allowlist">client.beta.organization.ipAllowlist.<a href="./src/resources/beta/organization/ip-allowlist.ts">retrieve</a>({ ...params }) -> BetaIPAllowlist</code>
- <code title="post /v1/organizations/ip_allowlist">client.beta.organization.ipAllowlist.<a href="./src/resources/beta/organization/ip-allowlist.ts">update</a>({ ...params }) -> BetaIPAllowlist</code>

### Analytics

Types:

- <code><a href="./src/resources/beta/organization/analytics/analytics.ts">BetaAnalyticsActor</a></code>
- <code><a href="./src/resources/beta/organization/analytics/analytics.ts">BetaAnalyticsActorType</a></code>
- <code><a href="./src/resources/beta/organization/analytics/analytics.ts">BetaAnalyticsAPIActor</a></code>
- <code><a href="./src/resources/beta/organization/analytics/analytics.ts">BetaAnalyticsArtifactActivity</a></code>
- <code><a href="./src/resources/beta/organization/analytics/analytics.ts">BetaAnalyticsArtifactGroupBy</a></code>
- <code><a href="./src/resources/beta/organization/analytics/analytics.ts">BetaAnalyticsChatCoworkUnifiedChatMetrics</a></code>
- <code><a href="./src/resources/beta/organization/analytics/analytics.ts">BetaAnalyticsChatCoworkUnifiedMetrics</a></code>
- <code><a href="./src/resources/beta/organization/analytics/analytics.ts">BetaAnalyticsChatCoworkUnifiedSessionsMetrics</a></code>
- <code><a href="./src/resources/beta/organization/analytics/analytics.ts">BetaAnalyticsChatMetrics</a></code>
- <code><a href="./src/resources/beta/organization/analytics/analytics.ts">BetaAnalyticsClaudeCodeMetrics</a></code>
- <code><a href="./src/resources/beta/organization/analytics/analytics.ts">BetaAnalyticsClaudeTagCategory</a></code>
- <code><a href="./src/resources/beta/organization/analytics/analytics.ts">BetaAnalyticsClaudeTagMetrics</a></code>
- <code><a href="./src/resources/beta/organization/analytics/analytics.ts">BetaAnalyticsConnectorActivity</a></code>
- <code><a href="./src/resources/beta/organization/analytics/analytics.ts">BetaAnalyticsConnectorChatCoworkUnifiedChatMetrics</a></code>
- <code><a href="./src/resources/beta/organization/analytics/analytics.ts">BetaAnalyticsConnectorChatCoworkUnifiedMetrics</a></code>
- <code><a href="./src/resources/beta/organization/analytics/analytics.ts">BetaAnalyticsConnectorChatCoworkUnifiedSessionsMetrics</a></code>
- <code><a href="./src/resources/beta/organization/analytics/analytics.ts">BetaAnalyticsConnectorChatMetrics</a></code>
- <code><a href="./src/resources/beta/organization/analytics/analytics.ts">BetaAnalyticsConnectorClaudeCodeMetrics</a></code>
- <code><a href="./src/resources/beta/organization/analytics/analytics.ts">BetaAnalyticsConnectorCoworkMetrics</a></code>
- <code><a href="./src/resources/beta/organization/analytics/analytics.ts">BetaAnalyticsConnectorGroupBy</a></code>
- <code><a href="./src/resources/beta/organization/analytics/analytics.ts">BetaAnalyticsConnectorOfficeMetrics</a></code>
- <code><a href="./src/resources/beta/organization/analytics/analytics.ts">BetaAnalyticsConnectorOfficeProductMetrics</a></code>
- <code><a href="./src/resources/beta/organization/analytics/analytics.ts">BetaAnalyticsContextWindow</a></code>
- <code><a href="./src/resources/beta/organization/analytics/analytics.ts">BetaAnalyticsCoreCodeMetrics</a></code>
- <code><a href="./src/resources/beta/organization/analytics/analytics.ts">BetaAnalyticsCostBucketedResult</a></code>
- <code><a href="./src/resources/beta/organization/analytics/analytics.ts">BetaAnalyticsCostReportTimeBucket</a></code>
- <code><a href="./src/resources/beta/organization/analytics/analytics.ts">BetaAnalyticsCostType</a></code>
- <code><a href="./src/resources/beta/organization/analytics/analytics.ts">BetaAnalyticsCostUsersItem</a></code>
- <code><a href="./src/resources/beta/organization/analytics/analytics.ts">BetaAnalyticsCoworkMetrics</a></code>
- <code><a href="./src/resources/beta/organization/analytics/analytics.ts">BetaAnalyticsDesignMetrics</a></code>
- <code><a href="./src/resources/beta/organization/analytics/analytics.ts">BetaAnalyticsFederatedActor</a></code>
- <code><a href="./src/resources/beta/organization/analytics/analytics.ts">BetaAnalyticsFederatedActorAWSProvider</a></code>
- <code><a href="./src/resources/beta/organization/analytics/analytics.ts">BetaAnalyticsFederatedActorAzureProvider</a></code>
- <code><a href="./src/resources/beta/organization/analytics/analytics.ts">BetaAnalyticsFederatedActorGCPProvider</a></code>
- <code><a href="./src/resources/beta/organization/analytics/analytics.ts">BetaAnalyticsFederatedActorOIDCProvider</a></code>
- <code><a href="./src/resources/beta/organization/analytics/analytics.ts">BetaAnalyticsFederatedActorProvider</a></code>
- <code><a href="./src/resources/beta/organization/analytics/analytics.ts">BetaAnalyticsGroupedCostType</a></code>
- <code><a href="./src/resources/beta/organization/analytics/analytics.ts">BetaAnalyticsInferenceGeoFilter</a></code>
- <code><a href="./src/resources/beta/organization/analytics/analytics.ts">BetaAnalyticsLinesOfCode</a></code>
- <code><a href="./src/resources/beta/organization/analytics/analytics.ts">BetaAnalyticsOfficeMetrics</a></code>
- <code><a href="./src/resources/beta/organization/analytics/analytics.ts">BetaAnalyticsOfficeProductMetrics</a></code>
- <code><a href="./src/resources/beta/organization/analytics/analytics.ts">BetaAnalyticsOrder</a></code>
- <code><a href="./src/resources/beta/organization/analytics/analytics.ts">BetaAnalyticsPluginActivity</a></code>
- <code><a href="./src/resources/beta/organization/analytics/analytics.ts">BetaAnalyticsPluginChatCoworkUnifiedMetrics</a></code>
- <code><a href="./src/resources/beta/organization/analytics/analytics.ts">BetaAnalyticsPluginClaudeCodeMetrics</a></code>
- <code><a href="./src/resources/beta/organization/analytics/analytics.ts">BetaAnalyticsPluginCoworkMetrics</a></code>
- <code><a href="./src/resources/beta/organization/analytics/analytics.ts">BetaAnalyticsPluginGroupBy</a></code>
- <code><a href="./src/resources/beta/organization/analytics/analytics.ts">BetaAnalyticsProductFilter</a></code>
- <code><a href="./src/resources/beta/organization/analytics/analytics.ts">BetaAnalyticsProjectActivity</a></code>
- <code><a href="./src/resources/beta/organization/analytics/analytics.ts">BetaAnalyticsProjectCreatorActor</a></code>
- <code><a href="./src/resources/beta/organization/analytics/analytics.ts">BetaAnalyticsProjectGroupBy</a></code>
- <code><a href="./src/resources/beta/organization/analytics/analytics.ts">BetaAnalyticsReportUserActor</a></code>
- <code><a href="./src/resources/beta/organization/analytics/analytics.ts">BetaAnalyticsScienceMetrics</a></code>
- <code><a href="./src/resources/beta/organization/analytics/analytics.ts">BetaAnalyticsServerToolUse</a></code>
- <code><a href="./src/resources/beta/organization/analytics/analytics.ts">BetaAnalyticsServiceAccountActor</a></code>
- <code><a href="./src/resources/beta/organization/analytics/analytics.ts">BetaAnalyticsServiceTier</a></code>
- <code><a href="./src/resources/beta/organization/analytics/analytics.ts">BetaAnalyticsSessionProjectActivity</a></code>
- <code><a href="./src/resources/beta/organization/analytics/analytics.ts">BetaAnalyticsSessionProjectGroupBy</a></code>
- <code><a href="./src/resources/beta/organization/analytics/analytics.ts">BetaAnalyticsSessionProjectStatus</a></code>
- <code><a href="./src/resources/beta/organization/analytics/analytics.ts">BetaAnalyticsSingleDayActivitySummary</a></code>
- <code><a href="./src/resources/beta/organization/analytics/analytics.ts">BetaAnalyticsSkillActivity</a></code>
- <code><a href="./src/resources/beta/organization/analytics/analytics.ts">BetaAnalyticsSkillChatCoworkUnifiedChatMetrics</a></code>
- <code><a href="./src/resources/beta/organization/analytics/analytics.ts">BetaAnalyticsSkillChatCoworkUnifiedMetrics</a></code>
- <code><a href="./src/resources/beta/organization/analytics/analytics.ts">BetaAnalyticsSkillChatCoworkUnifiedSessionsMetrics</a></code>
- <code><a href="./src/resources/beta/organization/analytics/analytics.ts">BetaAnalyticsSkillChatMetrics</a></code>
- <code><a href="./src/resources/beta/organization/analytics/analytics.ts">BetaAnalyticsSkillClaudeCodeMetrics</a></code>
- <code><a href="./src/resources/beta/organization/analytics/analytics.ts">BetaAnalyticsSkillCoworkMetrics</a></code>
- <code><a href="./src/resources/beta/organization/analytics/analytics.ts">BetaAnalyticsSkillGroupBy</a></code>
- <code><a href="./src/resources/beta/organization/analytics/analytics.ts">BetaAnalyticsSkillOfficeMetrics</a></code>
- <code><a href="./src/resources/beta/organization/analytics/analytics.ts">BetaAnalyticsSkillOfficeProductMetrics</a></code>
- <code><a href="./src/resources/beta/organization/analytics/analytics.ts">BetaAnalyticsSpeed</a></code>
- <code><a href="./src/resources/beta/organization/analytics/analytics.ts">BetaAnalyticsTimeBucketWidth</a></code>
- <code><a href="./src/resources/beta/organization/analytics/analytics.ts">BetaAnalyticsTokenType</a></code>
- <code><a href="./src/resources/beta/organization/analytics/analytics.ts">BetaAnalyticsToolActionCounts</a></code>
- <code><a href="./src/resources/beta/organization/analytics/analytics.ts">BetaAnalyticsToolActions</a></code>
- <code><a href="./src/resources/beta/organization/analytics/analytics.ts">BetaAnalyticsUsageBucketedResult</a></code>
- <code><a href="./src/resources/beta/organization/analytics/analytics.ts">BetaAnalyticsUsageCostInferenceGeo</a></code>
- <code><a href="./src/resources/beta/organization/analytics/analytics.ts">BetaAnalyticsUsageCostProductFilter</a></code>
- <code><a href="./src/resources/beta/organization/analytics/analytics.ts">BetaAnalyticsUsageCostSortOrder</a></code>
- <code><a href="./src/resources/beta/organization/analytics/analytics.ts">BetaAnalyticsUsageReportTimeBucket</a></code>
- <code><a href="./src/resources/beta/organization/analytics/analytics.ts">BetaAnalyticsUsageUsersItem</a></code>
- <code><a href="./src/resources/beta/organization/analytics/analytics.ts">BetaAnalyticsUser</a></code>
- <code><a href="./src/resources/beta/organization/analytics/analytics.ts">BetaAnalyticsUserActivity</a></code>
- <code><a href="./src/resources/beta/organization/analytics/analytics.ts">BetaAnalyticsUserActor</a></code>
- <code><a href="./src/resources/beta/organization/analytics/analytics.ts">BetaAnalyticsUserGroupBy</a></code>

#### Summaries

Methods:

- <code title="get /v1/organizations/analytics/summaries">client.beta.organization.analytics.summaries.<a href="./src/resources/beta/organization/analytics/summaries.ts">list</a>({ ...params }) -> BetaAnalyticsSingleDayActivitySummariesPageCursor</code>

#### Users

Methods:

- <code title="get /v1/organizations/analytics/users">client.beta.organization.analytics.users.<a href="./src/resources/beta/organization/analytics/users.ts">list</a>({ ...params }) -> BetaAnalyticsUserActivitiesPageCursor</code>

#### Apps

##### Chat

###### Projects

Methods:

- <code title="get /v1/organizations/analytics/apps/chat/projects">client.beta.organization.analytics.apps.chat.projects.<a href="./src/resources/beta/organization/analytics/apps/chat/projects.ts">list</a>({ ...params }) -> BetaAnalyticsProjectActivitiesPageCursor</code>

#### Projects

Methods:

- <code title="get /v1/organizations/analytics/projects">client.beta.organization.analytics.projects.<a href="./src/resources/beta/organization/analytics/projects.ts">list</a>({ ...params }) -> BetaAnalyticsSessionProjectActivitiesPageCursor</code>

#### Connectors

Methods:

- <code title="get /v1/organizations/analytics/connectors">client.beta.organization.analytics.connectors.<a href="./src/resources/beta/organization/analytics/connectors.ts">list</a>({ ...params }) -> BetaAnalyticsConnectorActivitiesPageCursor</code>

#### Plugins

Methods:

- <code title="get /v1/organizations/analytics/plugins">client.beta.organization.analytics.plugins.<a href="./src/resources/beta/organization/analytics/plugins.ts">list</a>({ ...params }) -> BetaAnalyticsPluginActivitiesPageCursor</code>

#### Skills

Methods:

- <code title="get /v1/organizations/analytics/skills">client.beta.organization.analytics.skills.<a href="./src/resources/beta/organization/analytics/skills.ts">list</a>({ ...params }) -> BetaAnalyticsSkillActivitiesPageCursor</code>

#### Artifacts

Methods:

- <code title="get /v1/organizations/analytics/artifacts">client.beta.organization.analytics.artifacts.<a href="./src/resources/beta/organization/analytics/artifacts.ts">list</a>({ ...params }) -> BetaAnalyticsArtifactActivitiesPageCursor</code>

#### Usage

Types:

- <code><a href="./src/resources/beta/organization/analytics/usage.ts">BetaAnalyticsUsageGroup</a></code>
- <code><a href="./src/resources/beta/organization/analytics/usage.ts">BetaAnalyticsUsageGroupBy</a></code>
- <code><a href="./src/resources/beta/organization/analytics/usage.ts">BetaAnalyticsUsageItem</a></code>
- <code><a href="./src/resources/beta/organization/analytics/usage.ts">BetaAnalyticsUsageMetrics</a></code>
- <code><a href="./src/resources/beta/organization/analytics/usage.ts">BetaAnalyticsUsageOrderBy</a></code>

Methods:

- <code title="get /v1/organizations/analytics/usage">client.beta.organization.analytics.usage.<a href="./src/resources/beta/organization/analytics/usage.ts">list</a>({ ...params }) -> BetaAnalyticsUsageItemsReportPageCursor</code>

#### Cost

Types:

- <code><a href="./src/resources/beta/organization/analytics/cost.ts">BetaAnalyticsCostGroup</a></code>
- <code><a href="./src/resources/beta/organization/analytics/cost.ts">BetaAnalyticsCostGroupBy</a></code>
- <code><a href="./src/resources/beta/organization/analytics/cost.ts">BetaAnalyticsCostItem</a></code>
- <code><a href="./src/resources/beta/organization/analytics/cost.ts">BetaAnalyticsCostMetrics</a></code>
- <code><a href="./src/resources/beta/organization/analytics/cost.ts">BetaAnalyticsCostOrderBy</a></code>

Methods:

- <code title="get /v1/organizations/analytics/cost">client.beta.organization.analytics.cost.<a href="./src/resources/beta/organization/analytics/cost.ts">list</a>({ ...params }) -> BetaAnalyticsCostItemsReportPageCursor</code>

#### UsageReport

Methods:

- <code title="get /v1/organizations/analytics/usage_report">client.beta.organization.analytics.usageReport.<a href="./src/resources/beta/organization/analytics/usage-report.ts">list</a>({ ...params }) -> BetaAnalyticsUsageReportTimeBucketsReportPageCursor</code>

#### UserUsageReport

Methods:

- <code title="get /v1/organizations/analytics/user_usage_report">client.beta.organization.analytics.userUsageReport.<a href="./src/resources/beta/organization/analytics/user-usage-report.ts">list</a>({ ...params }) -> BetaAnalyticsUsageUsersItemsReportPageCursor</code>

#### CostReport

Methods:

- <code title="get /v1/organizations/analytics/cost_report">client.beta.organization.analytics.costReport.<a href="./src/resources/beta/organization/analytics/cost-report.ts">list</a>({ ...params }) -> BetaAnalyticsCostReportTimeBucketsReportPageCursor</code>

#### UserCostReport

Methods:

- <code title="get /v1/organizations/analytics/user_cost_report">client.beta.organization.analytics.userCostReport.<a href="./src/resources/beta/organization/analytics/user-cost-report.ts">list</a>({ ...params }) -> BetaAnalyticsCostUsersItemsReportPageCursor</code>

### SpendLimits

Types:

- <code><a href="./src/resources/beta/organization/spend-limits/spend-limits.ts">BetaSpendLimit</a></code>
- <code><a href="./src/resources/beta/organization/spend-limits/spend-limits.ts">BetaSpendLimitAutoRaise</a></code>
- <code><a href="./src/resources/beta/organization/spend-limits/spend-limits.ts">BetaSpendLimitAutoRaiseRevertsTo</a></code>
- <code><a href="./src/resources/beta/organization/spend-limits/spend-limits.ts">BetaSpendLimitAutoRaiseRevertsToAmount</a></code>
- <code><a href="./src/resources/beta/organization/spend-limits/spend-limits.ts">BetaSpendLimitAutoRaiseRevertsToInherited</a></code>
- <code><a href="./src/resources/beta/organization/spend-limits/spend-limits.ts">BetaSpendLimitOrganizationScope</a></code>
- <code><a href="./src/resources/beta/organization/spend-limits/spend-limits.ts">BetaSpendLimitOrganizationServiceScope</a></code>
- <code><a href="./src/resources/beta/organization/spend-limits/spend-limits.ts">BetaSpendLimitPeriod</a></code>
- <code><a href="./src/resources/beta/organization/spend-limits/spend-limits.ts">BetaSpendLimitRBACGroupScope</a></code>
- <code><a href="./src/resources/beta/organization/spend-limits/spend-limits.ts">BetaSpendLimitScopedAPIKeyActor</a></code>
- <code><a href="./src/resources/beta/organization/spend-limits/spend-limits.ts">BetaSpendLimitSeatTierScope</a></code>
- <code><a href="./src/resources/beta/organization/spend-limits/spend-limits.ts">BetaSpendLimitUsageTierScope</a></code>
- <code><a href="./src/resources/beta/organization/spend-limits/spend-limits.ts">BetaSpendLimitUserActor</a></code>
- <code><a href="./src/resources/beta/organization/spend-limits/spend-limits.ts">BetaSpendLimitUserScope</a></code>
- <code><a href="./src/resources/beta/organization/spend-limits/spend-limits.ts">BetaSpendLimitWorkspaceScope</a></code>
- <code><a href="./src/resources/beta/organization/spend-limits/spend-limits.ts">BetaSpendLimitsAdminAPIWritesNotEnabledErrorDetails</a></code>
- <code><a href="./src/resources/beta/organization/spend-limits/spend-limits.ts">BetaSpendSummary</a></code>
- <code><a href="./src/resources/beta/organization/spend-limits/spend-limits.ts">SpendLimitDeleteResponse</a></code>
- <code><a href="./src/resources/beta/organization/spend-limits/spend-limits.ts">BetaSpendLimitsAdminAPIWritesNotEnabledError</a></code>

Methods:

- <code title="get /v1/organizations/spend_limits/{spend_limit_id}">client.beta.organization.spendLimits.<a href="./src/resources/beta/organization/spend-limits/spend-limits.ts">retrieve</a>(spendLimitID) -> BetaSpendLimit</code>
- <code title="get /v1/organizations/spend_limits">client.beta.organization.spendLimits.<a href="./src/resources/beta/organization/spend-limits/spend-limits.ts">list</a>({ ...params }) -> BetaSpendLimitsPageCursor</code>
- <code title="delete /v1/organizations/spend_limits/{spend_limit_id}">client.beta.organization.spendLimits.<a href="./src/resources/beta/organization/spend-limits/spend-limits.ts">delete</a>(spendLimitID) -> SpendLimitDeleteResponse</code>
- <code title="post /v1/organizations/spend_limits">client.beta.organization.spendLimits.<a href="./src/resources/beta/organization/spend-limits/spend-limits.ts">set</a>({ ...params }) -> BetaSpendLimit</code>

#### Effective

Methods:

- <code title="get /v1/organizations/spend_limits/effective">client.beta.organization.spendLimits.effective.<a href="./src/resources/beta/organization/spend-limits/effective.ts">list</a>({ ...params }) -> BetaSpendSummariesPageCursor</code>

#### IncreaseRequests

Types:

- <code><a href="./src/resources/beta/organization/spend-limits/increase-requests.ts">BetaSpendLimitIncreaseRequest</a></code>
- <code><a href="./src/resources/beta/organization/spend-limits/increase-requests.ts">BetaSpendLimitIncreaseRequestActor</a></code>
- <code><a href="./src/resources/beta/organization/spend-limits/increase-requests.ts">BetaSpendLimitIncreaseRequestAutoApprovalResolution</a></code>
- <code><a href="./src/resources/beta/organization/spend-limits/increase-requests.ts">BetaSpendLimitIncreaseRequestDecisionResolution</a></code>
- <code><a href="./src/resources/beta/organization/spend-limits/increase-requests.ts">BetaSpendLimitIncreaseRequestResolution</a></code>
- <code><a href="./src/resources/beta/organization/spend-limits/increase-requests.ts">BetaSpendLimitIncreaseRequestResolvedBy</a></code>
- <code><a href="./src/resources/beta/organization/spend-limits/increase-requests.ts">BetaSpendLimitIncreaseRequestStatus</a></code>
- <code><a href="./src/resources/beta/organization/spend-limits/increase-requests.ts">IncreaseRequestApproveResponse</a></code>

Methods:

- <code title="get /v1/organizations/spend_limit_increase_requests/{spend_limit_increase_request_id}">client.beta.organization.spendLimits.increaseRequests.<a href="./src/resources/beta/organization/spend-limits/increase-requests.ts">retrieve</a>(spendLimitIncreaseRequestID) -> BetaSpendLimitIncreaseRequest</code>
- <code title="get /v1/organizations/spend_limit_increase_requests">client.beta.organization.spendLimits.increaseRequests.<a href="./src/resources/beta/organization/spend-limits/increase-requests.ts">list</a>({ ...params }) -> BetaSpendLimitIncreaseRequestsPageCursor</code>
- <code title="post /v1/organizations/spend_limit_increase_requests/{spend_limit_increase_request_id}/approve">client.beta.organization.spendLimits.increaseRequests.<a href="./src/resources/beta/organization/spend-limits/increase-requests.ts">approve</a>(spendLimitIncreaseRequestID, { ...params }) -> IncreaseRequestApproveResponse</code>
- <code title="post /v1/organizations/spend_limit_increase_requests/{spend_limit_increase_request_id}/deny">client.beta.organization.spendLimits.increaseRequests.<a href="./src/resources/beta/organization/spend-limits/increase-requests.ts">deny</a>(spendLimitIncreaseRequestID, { ...params }) -> BetaSpendLimitIncreaseRequest</code>

### RBACGroups

Types:

- <code><a href="./src/resources/beta/organization/rbac-groups/rbac-groups.ts">BetaDeletedRBACGroup</a></code>
- <code><a href="./src/resources/beta/organization/rbac-groups/rbac-groups.ts">BetaRBACGroup</a></code>
- <code><a href="./src/resources/beta/organization/rbac-groups/rbac-groups.ts">BetaRBACGroupNotFoundErrorDetails</a></code>
- <code><a href="./src/resources/beta/organization/rbac-groups/rbac-groups.ts">BetaRBACGroupNotFoundError</a></code>

Methods:

- <code title="post /v1/organizations/rbac_groups">client.beta.organization.rbacGroups.<a href="./src/resources/beta/organization/rbac-groups/rbac-groups.ts">create</a>({ ...params }) -> BetaRBACGroup</code>
- <code title="get /v1/organizations/rbac_groups/{rbac_group_id}">client.beta.organization.rbacGroups.<a href="./src/resources/beta/organization/rbac-groups/rbac-groups.ts">retrieve</a>(rbacGroupID) -> BetaRBACGroup</code>
- <code title="post /v1/organizations/rbac_groups/{rbac_group_id}">client.beta.organization.rbacGroups.<a href="./src/resources/beta/organization/rbac-groups/rbac-groups.ts">update</a>(rbacGroupID, { ...params }) -> BetaRBACGroup</code>
- <code title="get /v1/organizations/rbac_groups">client.beta.organization.rbacGroups.<a href="./src/resources/beta/organization/rbac-groups/rbac-groups.ts">list</a>({ ...params }) -> BetaRBACGroupsPageCursor</code>
- <code title="delete /v1/organizations/rbac_groups/{rbac_group_id}">client.beta.organization.rbacGroups.<a href="./src/resources/beta/organization/rbac-groups/rbac-groups.ts">delete</a>(rbacGroupID) -> BetaDeletedRBACGroup</code>

#### Members

Types:

- <code><a href="./src/resources/beta/organization/rbac-groups/members.ts">BetaDeletedRBACGroupMember</a></code>
- <code><a href="./src/resources/beta/organization/rbac-groups/members.ts">BetaRBACGroupMember</a></code>

Methods:

- <code title="get /v1/organizations/rbac_groups/{rbac_group_id}/members">client.beta.organization.rbacGroups.members.<a href="./src/resources/beta/organization/rbac-groups/members.ts">list</a>(rbacGroupID, { ...params }) -> BetaRBACGroupMembersPageCursor</code>
- <code title="post /v1/organizations/rbac_groups/{rbac_group_id}/members">client.beta.organization.rbacGroups.members.<a href="./src/resources/beta/organization/rbac-groups/members.ts">add</a>(rbacGroupID, { ...params }) -> BetaRBACGroupMember</code>
- <code title="delete /v1/organizations/rbac_groups/{rbac_group_id}/members/{user_id}">client.beta.organization.rbacGroups.members.<a href="./src/resources/beta/organization/rbac-groups/members.ts">remove</a>(userID, { ...params }) -> BetaDeletedRBACGroupMember</code>

### RBACRoles

Types:

- <code><a href="./src/resources/beta/organization/rbac-roles/rbac-roles.ts">BetaRBACRole</a></code>
- <code><a href="./src/resources/beta/organization/rbac-roles/rbac-roles.ts">BetaRBACRoleSource</a></code>
- <code><a href="./src/resources/beta/organization/rbac-roles/rbac-roles.ts">BetaRBACRoleSourceBuiltIn</a></code>
- <code><a href="./src/resources/beta/organization/rbac-roles/rbac-roles.ts">BetaRBACRoleSourceCustom</a></code>

Methods:

- <code title="get /v1/organizations/rbac_roles/{rbac_role_id}">client.beta.organization.rbacRoles.<a href="./src/resources/beta/organization/rbac-roles/rbac-roles.ts">retrieve</a>(rbacRoleID) -> BetaRBACRole</code>
- <code title="get /v1/organizations/rbac_roles">client.beta.organization.rbacRoles.<a href="./src/resources/beta/organization/rbac-roles/rbac-roles.ts">list</a>({ ...params }) -> BetaRBACRolesPageCursor</code>

#### Permissions

Types:

- <code><a href="./src/resources/beta/organization/rbac-roles/permissions.ts">BetaRBACAllConnectorsPermissionResource</a></code>
- <code><a href="./src/resources/beta/organization/rbac-roles/permissions.ts">BetaRBACConnectorPermissionResource</a></code>
- <code><a href="./src/resources/beta/organization/rbac-roles/permissions.ts">BetaRBACConnectorScopePermissionResource</a></code>
- <code><a href="./src/resources/beta/organization/rbac-roles/permissions.ts">BetaRBACConnectorToolPermissionResource</a></code>
- <code><a href="./src/resources/beta/organization/rbac-roles/permissions.ts">BetaRBACOrganizationPermissionResource</a></code>
- <code><a href="./src/resources/beta/organization/rbac-roles/permissions.ts">BetaRBACRolePermission</a></code>

Methods:

- <code title="get /v1/organizations/rbac_roles/{rbac_role_id}/permissions">client.beta.organization.rbacRoles.permissions.<a href="./src/resources/beta/organization/rbac-roles/permissions.ts">list</a>(rbacRoleID, { ...params }) -> BetaRBACRolePermissionsPageCursor</code>

### Plugins

Types:

- <code><a href="./src/resources/beta/organization/plugins/plugins.ts">BetaDeletedPlugin</a></code>
- <code><a href="./src/resources/beta/organization/plugins/plugins.ts">BetaPlugin</a></code>
- <code><a href="./src/resources/beta/organization/plugins/plugins.ts">BetaPluginActor</a></code>
- <code><a href="./src/resources/beta/organization/plugins/plugins.ts">BetaPluginAPIActor</a></code>
- <code><a href="./src/resources/beta/organization/plugins/plugins.ts">BetaPluginComponent</a></code>
- <code><a href="./src/resources/beta/organization/plugins/plugins.ts">BetaPluginContentScan</a></code>
- <code><a href="./src/resources/beta/organization/plugins/plugins.ts">BetaPluginInstallationPreference</a></code>
- <code><a href="./src/resources/beta/organization/plugins/plugins.ts">BetaPluginInstallationTarget</a></code>
- <code><a href="./src/resources/beta/organization/plugins/plugins.ts">BetaPluginOwner</a></code>
- <code><a href="./src/resources/beta/organization/plugins/plugins.ts">BetaPluginOwnerOrganization</a></code>
- <code><a href="./src/resources/beta/organization/plugins/plugins.ts">BetaPluginOwnerType</a></code>
- <code><a href="./src/resources/beta/organization/plugins/plugins.ts">BetaPluginOwnerUser</a></code>
- <code><a href="./src/resources/beta/organization/plugins/plugins.ts">BetaPluginReach</a></code>
- <code><a href="./src/resources/beta/organization/plugins/plugins.ts">BetaPluginShareTarget</a></code>
- <code><a href="./src/resources/beta/organization/plugins/plugins.ts">BetaPluginTargetOrganization</a></code>
- <code><a href="./src/resources/beta/organization/plugins/plugins.ts">BetaPluginTargetOrganizationMember</a></code>
- <code><a href="./src/resources/beta/organization/plugins/plugins.ts">BetaPluginTargetRBACGroup</a></code>
- <code><a href="./src/resources/beta/organization/plugins/plugins.ts">BetaPluginUserActor</a></code>

Methods:

- <code title="post /v1/organizations/plugins">client.beta.organization.plugins.<a href="./src/resources/beta/organization/plugins/plugins.ts">create</a>({ ...params }) -> BetaPlugin</code>
- <code title="get /v1/organizations/plugins/{plugin_id}">client.beta.organization.plugins.<a href="./src/resources/beta/organization/plugins/plugins.ts">retrieve</a>(pluginID, { ...params }) -> BetaPlugin</code>
- <code title="post /v1/organizations/plugins/{plugin_id}">client.beta.organization.plugins.<a href="./src/resources/beta/organization/plugins/plugins.ts">update</a>(pluginID, { ...params }) -> BetaPlugin</code>
- <code title="get /v1/organizations/plugins">client.beta.organization.plugins.<a href="./src/resources/beta/organization/plugins/plugins.ts">list</a>({ ...params }) -> BetaPluginsPageCursor</code>
- <code title="delete /v1/organizations/plugins/{plugin_id}">client.beta.organization.plugins.<a href="./src/resources/beta/organization/plugins/plugins.ts">delete</a>(pluginID, { ...params }) -> BetaDeletedPlugin</code>

#### Versions

Types:

- <code><a href="./src/resources/beta/organization/plugins/versions.ts">BetaPluginVersion</a></code>

Methods:

- <code title="post /v1/organizations/plugins/{plugin_id}/versions">client.beta.organization.plugins.versions.<a href="./src/resources/beta/organization/plugins/versions.ts">create</a>(pluginID, { ...params }) -> BetaPluginVersion</code>
- <code title="get /v1/organizations/plugins/{plugin_id}/versions/{version}">client.beta.organization.plugins.versions.<a href="./src/resources/beta/organization/plugins/versions.ts">retrieve</a>(version, { ...params }) -> BetaPluginVersion</code>
- <code title="get /v1/organizations/plugins/{plugin_id}/versions">client.beta.organization.plugins.versions.<a href="./src/resources/beta/organization/plugins/versions.ts">list</a>(pluginID, { ...params }) -> BetaPluginVersionsPageCursor</code>
- <code title="get /v1/organizations/plugins/{plugin_id}/versions/{version}/content">client.beta.organization.plugins.versions.<a href="./src/resources/beta/organization/plugins/versions.ts">download</a>(version, { ...params }) -> Response</code>

#### InstallationSettings

Types:

- <code><a href="./src/resources/beta/organization/plugins/installation-settings.ts">BetaDeletedPluginInstallationSetting</a></code>
- <code><a href="./src/resources/beta/organization/plugins/installation-settings.ts">BetaPluginInstallationSetting</a></code>

Methods:

- <code title="post /v1/organizations/plugins/{plugin_id}/installation_settings/{target}">client.beta.organization.plugins.installationSettings.<a href="./src/resources/beta/organization/plugins/installation-settings.ts">update</a>(target, { ...params }) -> BetaPluginInstallationSetting</code>
- <code title="get /v1/organizations/plugins/{plugin_id}/installation_settings">client.beta.organization.plugins.installationSettings.<a href="./src/resources/beta/organization/plugins/installation-settings.ts">list</a>(pluginID, { ...params }) -> BetaPluginInstallationSettingsPageCursor</code>
- <code title="delete /v1/organizations/plugins/{plugin_id}/installation_settings/{target}">client.beta.organization.plugins.installationSettings.<a href="./src/resources/beta/organization/plugins/installation-settings.ts">remove</a>(target, { ...params }) -> BetaDeletedPluginInstallationSetting</code>

#### Shares

Types:

- <code><a href="./src/resources/beta/organization/plugins/shares.ts">BetaPluginShare</a></code>

Methods:

- <code title="get /v1/organizations/plugins/{plugin_id}/shares">client.beta.organization.plugins.shares.<a href="./src/resources/beta/organization/plugins/shares.ts">list</a>(pluginID, { ...params }) -> BetaPluginSharesPageCursor</code>

### PluginMarketplaces

Types:

- <code><a href="./src/resources/beta/organization/plugin-marketplaces.ts">BetaPluginMarketplace</a></code>
- <code><a href="./src/resources/beta/organization/plugin-marketplaces.ts">BetaPluginMarketplaceSource</a></code>
- <code><a href="./src/resources/beta/organization/plugin-marketplaces.ts">BetaPluginMarketplaceValidationPluginErrorObject</a></code>
- <code><a href="./src/resources/beta/organization/plugin-marketplaces.ts">BetaPluginMarketplaceValidationPluginWarning</a></code>
- <code><a href="./src/resources/beta/organization/plugin-marketplaces.ts">BetaPluginMarketplaceValidationPluginWarnings</a></code>
- <code><a href="./src/resources/beta/organization/plugin-marketplaces.ts">BetaPluginMarketplaceValidationReport</a></code>
- <code><a href="./src/resources/beta/organization/plugin-marketplaces.ts">BetaPluginMarketplaceValidationPluginError</a></code>

Methods:

- <code title="get /v1/organizations/plugin_marketplaces/{marketplace_id}">client.beta.organization.pluginMarketplaces.<a href="./src/resources/beta/organization/plugin-marketplaces.ts">retrieve</a>(marketplaceID, { ...params }) -> BetaPluginMarketplace</code>
- <code title="post /v1/organizations/plugin_marketplaces/{marketplace_id}">client.beta.organization.pluginMarketplaces.<a href="./src/resources/beta/organization/plugin-marketplaces.ts">update</a>(marketplaceID, { ...params }) -> BetaPluginMarketplace</code>
- <code title="get /v1/organizations/plugin_marketplaces">client.beta.organization.pluginMarketplaces.<a href="./src/resources/beta/organization/plugin-marketplaces.ts">list</a>({ ...params }) -> BetaPluginMarketplacesPageCursor</code>
- <code title="post /v1/organizations/plugin_marketplaces/validate_archive">client.beta.organization.pluginMarketplaces.<a href="./src/resources/beta/organization/plugin-marketplaces.ts">validateArchive</a>({ ...params }) -> BetaPluginMarketplaceValidationReport</code>
- <code title="post /v1/organizations/plugin_marketplaces/validate_repository">client.beta.organization.pluginMarketplaces.<a href="./src/resources/beta/organization/plugin-marketplaces.ts">validateRepository</a>({ ...params }) -> BetaPluginMarketplaceValidationReport</code>

### Academy

#### Enrollments

Types:

- <code><a href="./src/resources/beta/organization/academy/enrollments.ts">BetaAcademyEnrollment</a></code>
- <code><a href="./src/resources/beta/organization/academy/enrollments.ts">BetaAcademyEnrollmentCompletedStatus</a></code>
- <code><a href="./src/resources/beta/organization/academy/enrollments.ts">BetaAcademyEnrollmentEnrolledStatus</a></code>
- <code><a href="./src/resources/beta/organization/academy/enrollments.ts">BetaAcademyEnrollmentInProgressStatus</a></code>
- <code><a href="./src/resources/beta/organization/academy/enrollments.ts">BetaAcademyEnrollmentStatus</a></code>
- <code><a href="./src/resources/beta/organization/academy/enrollments.ts">BetaAcademyEnrollmentUserActor</a></code>
- <code><a href="./src/resources/beta/organization/academy/enrollments.ts">BetaAcademyEnrollmentWithdrawnStatus</a></code>

Methods:

- <code title="get /v1/organizations/academy/enrollments">client.beta.organization.academy.enrollments.<a href="./src/resources/beta/organization/academy/enrollments.ts">list</a>({ ...params }) -> BetaAcademyEnrollmentsPageCursor</code>

### Connectors

Types:

- <code><a href="./src/resources/beta/organization/connectors/connectors.ts">BetaConnector</a></code>
- <code><a href="./src/resources/beta/organization/connectors/connectors.ts">BetaConnectorAPIActor</a></code>
- <code><a href="./src/resources/beta/organization/connectors/connectors.ts">BetaConnectorPreviouslyRemovedErrorDetails</a></code>
- <code><a href="./src/resources/beta/organization/connectors/connectors.ts">BetaConnectorRequiresSetupErrorDetails</a></code>
- <code><a href="./src/resources/beta/organization/connectors/connectors.ts">BetaConnectorSystemActor</a></code>
- <code><a href="./src/resources/beta/organization/connectors/connectors.ts">BetaConnectorToolPolicy</a></code>
- <code><a href="./src/resources/beta/organization/connectors/connectors.ts">BetaConnectorUnavailableErrorDetails</a></code>
- <code><a href="./src/resources/beta/organization/connectors/connectors.ts">BetaConnectorUserActor</a></code>
- <code><a href="./src/resources/beta/organization/connectors/connectors.ts">BetaDirectoryConnector</a></code>
- <code><a href="./src/resources/beta/organization/connectors/connectors.ts">BetaTooManyConnectorsErrorDetails</a></code>
- <code><a href="./src/resources/beta/organization/connectors/connectors.ts">BetaConnectorPreviouslyRemovedError</a></code>
- <code><a href="./src/resources/beta/organization/connectors/connectors.ts">BetaConnectorRequiresSetupError</a></code>
- <code><a href="./src/resources/beta/organization/connectors/connectors.ts">BetaConnectorUnavailableError</a></code>
- <code><a href="./src/resources/beta/organization/connectors/connectors.ts">BetaTooManyConnectorsError</a></code>

Methods:

- <code title="get /v1/organizations/connectors/{connector_id}">client.beta.organization.connectors.<a href="./src/resources/beta/organization/connectors/connectors.ts">retrieve</a>(connectorID, { ...params }) -> BetaConnector</code>
- <code title="get /v1/organizations/connectors">client.beta.organization.connectors.<a href="./src/resources/beta/organization/connectors/connectors.ts">list</a>({ ...params }) -> BetaConnectorsPageCursor</code>

#### RBACRoles

Types:

- <code><a href="./src/resources/beta/organization/connectors/rbac-roles.ts">BetaConnectorRBACRole</a></code>

Methods:

- <code title="get /v1/organizations/connectors/{connector_id}/rbac_roles">client.beta.organization.connectors.rbacRoles.<a href="./src/resources/beta/organization/connectors/rbac-roles.ts">list</a>(connectorID, { ...params }) -> BetaConnectorRBACRolesPageCursor</code>

### ConnectorRequests

Types:

- <code><a href="./src/resources/beta/organization/connector-requests/connector-requests.ts">BetaConnectorRequest</a></code>
- <code><a href="./src/resources/beta/organization/connector-requests/connector-requests.ts">BetaConnectorRequestApprovedErrorDetails</a></code>
- <code><a href="./src/resources/beta/organization/connector-requests/connector-requests.ts">BetaConnectorRequestDeniedErrorDetails</a></code>
- <code><a href="./src/resources/beta/organization/connector-requests/connector-requests.ts">BetaConnectorRequestResolvedBy</a></code>
- <code><a href="./src/resources/beta/organization/connector-requests/connector-requests.ts">BetaConnectorRequestStatus</a></code>
- <code><a href="./src/resources/beta/organization/connector-requests/connector-requests.ts">BetaTooManyConnectorRequestsErrorDetails</a></code>
- <code><a href="./src/resources/beta/organization/connector-requests/connector-requests.ts">BetaConnectorRequestApprovedError</a></code>
- <code><a href="./src/resources/beta/organization/connector-requests/connector-requests.ts">BetaConnectorRequestDeniedError</a></code>
- <code><a href="./src/resources/beta/organization/connector-requests/connector-requests.ts">BetaTooManyConnectorRequestsError</a></code>

Methods:

- <code title="get /v1/organizations/connector_requests/{directory_connector_id}">client.beta.organization.connectorRequests.<a href="./src/resources/beta/organization/connector-requests/connector-requests.ts">retrieve</a>(directoryConnectorID, { ...params }) -> BetaConnectorRequest</code>
- <code title="get /v1/organizations/connector_requests">client.beta.organization.connectorRequests.<a href="./src/resources/beta/organization/connector-requests/connector-requests.ts">list</a>({ ...params }) -> BetaConnectorRequestsPageCursor</code>
- <code title="post /v1/organizations/connector_requests/{directory_connector_id}/approve">client.beta.organization.connectorRequests.<a href="./src/resources/beta/organization/connector-requests/connector-requests.ts">approve</a>(directoryConnectorID, { ...params }) -> BetaConnectorRequest</code>
- <code title="post /v1/organizations/connector_requests/{directory_connector_id}/deny">client.beta.organization.connectorRequests.<a href="./src/resources/beta/organization/connector-requests/connector-requests.ts">deny</a>(directoryConnectorID, { ...params }) -> BetaConnectorRequest</code>

#### Requesters

Types:

- <code><a href="./src/resources/beta/organization/connector-requests/requesters.ts">BetaConnectorRequestRequester</a></code>

Methods:

- <code title="get /v1/organizations/connector_requests/{directory_connector_id}/requesters">client.beta.organization.connectorRequests.requesters.<a href="./src/resources/beta/organization/connector-requests/requesters.ts">list</a>(directoryConnectorID, { ...params }) -> BetaConnectorRequestRequestersPageCursor</code>

### ConnectorRequestBlocks

Types:

- <code><a href="./src/resources/beta/organization/connector-request-blocks.ts">BetaBlockNotRecordedErrorDetails</a></code>
- <code><a href="./src/resources/beta/organization/connector-request-blocks.ts">BetaBlockNotRemovedErrorDetails</a></code>
- <code><a href="./src/resources/beta/organization/connector-request-blocks.ts">BetaConnectorRequestBlock</a></code>
- <code><a href="./src/resources/beta/organization/connector-request-blocks.ts">BetaDeletedConnectorRequestBlock</a></code>
- <code><a href="./src/resources/beta/organization/connector-request-blocks.ts">BetaBlockNotRecordedError</a></code>
- <code><a href="./src/resources/beta/organization/connector-request-blocks.ts">BetaBlockNotRemovedError</a></code>

Methods:

- <code title="get /v1/organizations/connector_request_blocks/{directory_connector_id}">client.beta.organization.connectorRequestBlocks.<a href="./src/resources/beta/organization/connector-request-blocks.ts">retrieve</a>(directoryConnectorID, { ...params }) -> BetaConnectorRequestBlock</code>
- <code title="get /v1/organizations/connector_request_blocks">client.beta.organization.connectorRequestBlocks.<a href="./src/resources/beta/organization/connector-request-blocks.ts">list</a>({ ...params }) -> BetaConnectorRequestBlocksPageCursor</code>
- <code title="delete /v1/organizations/connector_request_blocks/{directory_connector_id}">client.beta.organization.connectorRequestBlocks.<a href="./src/resources/beta/organization/connector-request-blocks.ts">delete</a>(directoryConnectorID, { ...params }) -> BetaDeletedConnectorRequestBlock</code>
- <code title="post /v1/organizations/connector_request_blocks/{directory_connector_id}">client.beta.organization.connectorRequestBlocks.<a href="./src/resources/beta/organization/connector-request-blocks.ts">set</a>(directoryConnectorID, { ...params }) -> BetaConnectorRequestBlock</code>

### TelemetryDestinations

Types:

- <code><a href="./src/resources/beta/organization/telemetry-destinations/telemetry-destinations.ts">BetaDeletedTelemetryDestination</a></code>
- <code><a href="./src/resources/beta/organization/telemetry-destinations/telemetry-destinations.ts">BetaTelemetryDestination</a></code>
- <code><a href="./src/resources/beta/organization/telemetry-destinations/telemetry-destinations.ts">BetaTelemetryDestinationContentMode</a></code>
- <code><a href="./src/resources/beta/organization/telemetry-destinations/telemetry-destinations.ts">BetaTelemetryDestinationDeliveryHealth</a></code>
- <code><a href="./src/resources/beta/organization/telemetry-destinations/telemetry-destinations.ts">BetaTelemetryDestinationDisabledReason</a></code>
- <code><a href="./src/resources/beta/organization/telemetry-destinations/telemetry-destinations.ts">BetaTelemetryDestinationDisabledReasonCaller</a></code>
- <code><a href="./src/resources/beta/organization/telemetry-destinations/telemetry-destinations.ts">BetaTelemetryDestinationDisabledReasonInvalidAddress</a></code>
- <code><a href="./src/resources/beta/organization/telemetry-destinations/telemetry-destinations.ts">BetaTelemetryDestinationDisabledReasonRedirect</a></code>
- <code><a href="./src/resources/beta/organization/telemetry-destinations/telemetry-destinations.ts">BetaTelemetryDestinationDisabledReasonSustainedFailure</a></code>
- <code><a href="./src/resources/beta/organization/telemetry-destinations/telemetry-destinations.ts">BetaTelemetryDestinationSignalDeliveryHealth</a></code>
- <code><a href="./src/resources/beta/organization/telemetry-destinations/telemetry-destinations.ts">BetaTelemetryDestinationState</a></code>
- <code><a href="./src/resources/beta/organization/telemetry-destinations/telemetry-destinations.ts">BetaTelemetryDestinationStateDisabled</a></code>
- <code><a href="./src/resources/beta/organization/telemetry-destinations/telemetry-destinations.ts">BetaTelemetryDestinationStateDisabledParams</a></code>
- <code><a href="./src/resources/beta/organization/telemetry-destinations/telemetry-destinations.ts">BetaTelemetryDestinationStateEnabled</a></code>
- <code><a href="./src/resources/beta/organization/telemetry-destinations/telemetry-destinations.ts">BetaTelemetryDestinationStateEnabledParams</a></code>
- <code><a href="./src/resources/beta/organization/telemetry-destinations/telemetry-destinations.ts">BetaTelemetryDestinationStateParams</a></code>
- <code><a href="./src/resources/beta/organization/telemetry-destinations/telemetry-destinations.ts">BetaTelemetryDestinationTestFailure</a></code>
- <code><a href="./src/resources/beta/organization/telemetry-destinations/telemetry-destinations.ts">BetaTelemetryDestinationTestResponse</a></code>
- <code><a href="./src/resources/beta/organization/telemetry-destinations/telemetry-destinations.ts">BetaTelemetryDestinationTestResult</a></code>
- <code><a href="./src/resources/beta/organization/telemetry-destinations/telemetry-destinations.ts">BetaTelemetryDestinationTestSuccess</a></code>
- <code><a href="./src/resources/beta/organization/telemetry-destinations/telemetry-destinations.ts">BetaTelemetryDestinationTraces</a></code>
- <code><a href="./src/resources/beta/organization/telemetry-destinations/telemetry-destinations.ts">BetaTelemetryDestinationTracesParams</a></code>
- <code><a href="./src/resources/beta/organization/telemetry-destinations/telemetry-destinations.ts">BetaTelemetryDestinationWorkspaces</a></code>
- <code><a href="./src/resources/beta/organization/telemetry-destinations/telemetry-destinations.ts">BetaTelemetryDestinationWorkspacesAll</a></code>
- <code><a href="./src/resources/beta/organization/telemetry-destinations/telemetry-destinations.ts">BetaTelemetryDestinationWorkspacesAllParams</a></code>
- <code><a href="./src/resources/beta/organization/telemetry-destinations/telemetry-destinations.ts">BetaTelemetryDestinationWorkspacesExclude</a></code>
- <code><a href="./src/resources/beta/organization/telemetry-destinations/telemetry-destinations.ts">BetaTelemetryDestinationWorkspacesExcludeParams</a></code>
- <code><a href="./src/resources/beta/organization/telemetry-destinations/telemetry-destinations.ts">BetaTelemetryDestinationWorkspacesInclude</a></code>
- <code><a href="./src/resources/beta/organization/telemetry-destinations/telemetry-destinations.ts">BetaTelemetryDestinationWorkspacesIncludeParams</a></code>
- <code><a href="./src/resources/beta/organization/telemetry-destinations/telemetry-destinations.ts">BetaTelemetryDestinationWorkspacesParams</a></code>

Methods:

- <code title="post /v1/organizations/telemetry_destinations">client.beta.organization.telemetryDestinations.<a href="./src/resources/beta/organization/telemetry-destinations/telemetry-destinations.ts">create</a>({ ...params }) -> BetaTelemetryDestination</code>
- <code title="get /v1/organizations/telemetry_destinations/{destination_id}">client.beta.organization.telemetryDestinations.<a href="./src/resources/beta/organization/telemetry-destinations/telemetry-destinations.ts">retrieve</a>(destinationID, { ...params }) -> BetaTelemetryDestination</code>
- <code title="post /v1/organizations/telemetry_destinations/{destination_id}">client.beta.organization.telemetryDestinations.<a href="./src/resources/beta/organization/telemetry-destinations/telemetry-destinations.ts">update</a>(destinationID, { ...params }) -> BetaTelemetryDestination</code>
- <code title="get /v1/organizations/telemetry_destinations">client.beta.organization.telemetryDestinations.<a href="./src/resources/beta/organization/telemetry-destinations/telemetry-destinations.ts">list</a>({ ...params }) -> BetaTelemetryDestinationsPageCursor</code>
- <code title="delete /v1/organizations/telemetry_destinations/{destination_id}">client.beta.organization.telemetryDestinations.<a href="./src/resources/beta/organization/telemetry-destinations/telemetry-destinations.ts">delete</a>(destinationID, { ...params }) -> BetaDeletedTelemetryDestination</code>
- <code title="post /v1/organizations/telemetry_destinations/{destination_id}/test">client.beta.organization.telemetryDestinations.<a href="./src/resources/beta/organization/telemetry-destinations/telemetry-destinations.ts">test</a>(destinationID, { ...params }) -> BetaTelemetryDestinationTestResponse</code>

#### Workspaces

Types:

- <code><a href="./src/resources/beta/organization/telemetry-destinations/workspaces.ts">BetaDeletedTelemetryDestinationWorkspace</a></code>
- <code><a href="./src/resources/beta/organization/telemetry-destinations/workspaces.ts">BetaTelemetryDestinationWorkspace</a></code>

Methods:

- <code title="get /v1/organizations/telemetry_destinations/{destination_id}/workspaces">client.beta.organization.telemetryDestinations.workspaces.<a href="./src/resources/beta/organization/telemetry-destinations/workspaces.ts">list</a>(destinationID, { ...params }) -> BetaTelemetryDestinationWorkspacesPageCursor</code>
- <code title="post /v1/organizations/telemetry_destinations/{destination_id}/workspaces/{workspace_id}">client.beta.organization.telemetryDestinations.workspaces.<a href="./src/resources/beta/organization/telemetry-destinations/workspaces.ts">add</a>(workspaceID, { ...params }) -> BetaTelemetryDestinationWorkspace</code>
- <code title="delete /v1/organizations/telemetry_destinations/{destination_id}/workspaces/{workspace_id}">client.beta.organization.telemetryDestinations.workspaces.<a href="./src/resources/beta/organization/telemetry-destinations/workspaces.ts">remove</a>(workspaceID, { ...params }) -> BetaDeletedTelemetryDestinationWorkspace</code>

### Webhooks

Types:

- <code><a href="./src/resources/beta/organization/webhooks.ts">BetaDeletedOrganizationWebhookEndpoint</a></code>
- <code><a href="./src/resources/beta/organization/webhooks.ts">BetaNewOrganizationWebhookEndpoint</a></code>
- <code><a href="./src/resources/beta/organization/webhooks.ts">BetaOrganizationWebhookEndpoint</a></code>
- <code><a href="./src/resources/beta/organization/webhooks.ts">BetaOrganizationWebhookEndpointSigningSecret</a></code>
- <code><a href="./src/resources/beta/organization/webhooks.ts">BetaOrganizationWebhookEndpointState</a></code>

Methods:

- <code title="post /v1/organizations/webhooks">client.beta.organization.webhooks.<a href="./src/resources/beta/organization/webhooks.ts">create</a>({ ...params }) -> BetaNewOrganizationWebhookEndpoint</code>
- <code title="get /v1/organizations/webhooks/{webhook_endpoint_id}">client.beta.organization.webhooks.<a href="./src/resources/beta/organization/webhooks.ts">retrieve</a>(webhookEndpointID, { ...params }) -> BetaOrganizationWebhookEndpoint</code>
- <code title="post /v1/organizations/webhooks/{webhook_endpoint_id}">client.beta.organization.webhooks.<a href="./src/resources/beta/organization/webhooks.ts">update</a>(webhookEndpointID, { ...params }) -> BetaOrganizationWebhookEndpoint</code>
- <code title="get /v1/organizations/webhooks">client.beta.organization.webhooks.<a href="./src/resources/beta/organization/webhooks.ts">list</a>({ ...params }) -> BetaOrganizationWebhookEndpointsPage</code>
- <code title="delete /v1/organizations/webhooks/{webhook_endpoint_id}">client.beta.organization.webhooks.<a href="./src/resources/beta/organization/webhooks.ts">delete</a>(webhookEndpointID, { ...params }) -> BetaDeletedOrganizationWebhookEndpoint</code>
- <code title="post /v1/organizations/webhooks/{webhook_endpoint_id}/regenerate_signing_secret">client.beta.organization.webhooks.<a href="./src/resources/beta/organization/webhooks.ts">regenerateSigningSecret</a>(webhookEndpointID, { ...params }) -> BetaOrganizationWebhookEndpointSigningSecret</code>

### Apps

#### ProjectTagKeys

Types:

- <code><a href="./src/resources/beta/organization/apps/project-tag-keys/project-tag-keys.ts">BetaProjectTagKey</a></code>
- <code><a href="./src/resources/beta/organization/apps/project-tag-keys/project-tag-keys.ts">BetaTagKeyArchivedErrorDetails</a></code>
- <code><a href="./src/resources/beta/organization/apps/project-tag-keys/project-tag-keys.ts">BetaTagKeyNotListErrorDetails</a></code>
- <code><a href="./src/resources/beta/organization/apps/project-tag-keys/project-tag-keys.ts">BetaTagValueArchivedErrorDetails</a></code>
- <code><a href="./src/resources/beta/organization/apps/project-tag-keys/project-tag-keys.ts">BetaTagValueNotOnListErrorDetails</a></code>
- <code><a href="./src/resources/beta/organization/apps/project-tag-keys/project-tag-keys.ts">BetaTooManyListedTagValuesErrorDetails</a></code>
- <code><a href="./src/resources/beta/organization/apps/project-tag-keys/project-tag-keys.ts">BetaTooManyUnlistedTagValuesErrorDetails</a></code>
- <code><a href="./src/resources/beta/organization/apps/project-tag-keys/project-tag-keys.ts">BetaUnknownTagKeyErrorDetails</a></code>
- <code><a href="./src/resources/beta/organization/apps/project-tag-keys/project-tag-keys.ts">BetaTagKeyArchivedError</a></code>
- <code><a href="./src/resources/beta/organization/apps/project-tag-keys/project-tag-keys.ts">BetaTagKeyNotListError</a></code>
- <code><a href="./src/resources/beta/organization/apps/project-tag-keys/project-tag-keys.ts">BetaTagValueArchivedError</a></code>
- <code><a href="./src/resources/beta/organization/apps/project-tag-keys/project-tag-keys.ts">BetaTagValueNotOnListError</a></code>
- <code><a href="./src/resources/beta/organization/apps/project-tag-keys/project-tag-keys.ts">BetaTooManyListedTagValuesError</a></code>
- <code><a href="./src/resources/beta/organization/apps/project-tag-keys/project-tag-keys.ts">BetaTooManyUnlistedTagValuesError</a></code>
- <code><a href="./src/resources/beta/organization/apps/project-tag-keys/project-tag-keys.ts">BetaUnknownTagKeyError</a></code>

Methods:

- <code title="get /v1/organizations/apps/project_tag_keys/{project_tag_key_id}">client.beta.organization.apps.projectTagKeys.<a href="./src/resources/beta/organization/apps/project-tag-keys/project-tag-keys.ts">retrieve</a>(projectTagKeyID, { ...params }) -> BetaProjectTagKey</code>
- <code title="get /v1/organizations/apps/project_tag_keys">client.beta.organization.apps.projectTagKeys.<a href="./src/resources/beta/organization/apps/project-tag-keys/project-tag-keys.ts">list</a>({ ...params }) -> BetaProjectTagKeysPageCursor</code>

##### Values

Types:

- <code><a href="./src/resources/beta/organization/apps/project-tag-keys/values.ts">BetaProjectTagValue</a></code>

Methods:

- <code title="post /v1/organizations/apps/project_tag_keys/{project_tag_key_id}/values">client.beta.organization.apps.projectTagKeys.values.<a href="./src/resources/beta/organization/apps/project-tag-keys/values.ts">create</a>(projectTagKeyID, { ...params }) -> BetaProjectTagValue</code>
- <code title="get /v1/organizations/apps/project_tag_keys/{project_tag_key_id}/values">client.beta.organization.apps.projectTagKeys.values.<a href="./src/resources/beta/organization/apps/project-tag-keys/values.ts">list</a>(projectTagKeyID, { ...params }) -> BetaProjectTagValuesPageCursor</code>

#### Projects

##### Tags

Types:

- <code><a href="./src/resources/beta/organization/apps/projects/tags.ts">BetaProjectTags</a></code>

Methods:

- <code title="get /v1/organizations/apps/projects/{claude_project_id}/tags">client.beta.organization.apps.projects.tags.<a href="./src/resources/beta/organization/apps/projects/tags.ts">retrieve</a>(claudeProjectID, { ...params }) -> BetaProjectTags</code>
- <code title="post /v1/organizations/apps/projects/{claude_project_id}/tags">client.beta.organization.apps.projects.tags.<a href="./src/resources/beta/organization/apps/projects/tags.ts">update</a>(claudeProjectID, { ...params }) -> BetaProjectTags</code>

### ClaudeCode

#### ManagedSettings

Types:

- <code><a href="./src/resources/beta/organization/claude-code/managed-settings/managed-settings.ts">BetaCMEKFeatureUnsupportedErrorDetails</a></code>
- <code><a href="./src/resources/beta/organization/claude-code/managed-settings/managed-settings.ts">BetaRBACGroupManagedSettingsNotFoundErrorDetails</a></code>
- <code><a href="./src/resources/beta/organization/claude-code/managed-settings/managed-settings.ts">BetaRBACGroupOrderLimitExceededErrorDetails</a></code>
- <code><a href="./src/resources/beta/organization/claude-code/managed-settings/managed-settings.ts">BetaSettingsDocumentLimitExceededErrorDetails</a></code>
- <code><a href="./src/resources/beta/organization/claude-code/managed-settings/managed-settings.ts">BetaSettingsHistoryLimitExceededErrorDetails</a></code>
- <code><a href="./src/resources/beta/organization/claude-code/managed-settings/managed-settings.ts">BetaCMEKFeatureUnsupportedError</a></code>
- <code><a href="./src/resources/beta/organization/claude-code/managed-settings/managed-settings.ts">BetaRBACGroupOrderLimitExceededError</a></code>
- <code><a href="./src/resources/beta/organization/claude-code/managed-settings/managed-settings.ts">BetaSettingsDocumentLimitExceededError</a></code>
- <code><a href="./src/resources/beta/organization/claude-code/managed-settings/managed-settings.ts">BetaSettingsHistoryLimitExceededError</a></code>
- <code><a href="./src/resources/beta/organization/claude-code/managed-settings/managed-settings.ts">BetaRBACGroupManagedSettingsNotFoundError</a></code>

##### Configuration

Types:

- <code><a href="./src/resources/beta/organization/claude-code/managed-settings/configuration.ts">BetaClaudeCodeManagedSettingsConfiguration</a></code>
- <code><a href="./src/resources/beta/organization/claude-code/managed-settings/configuration.ts">BetaClaudeCodeManagedSettingsMode</a></code>
- <code><a href="./src/resources/beta/organization/claude-code/managed-settings/configuration.ts">BetaClaudeCodeManagedSettingsModeParam</a></code>
- <code><a href="./src/resources/beta/organization/claude-code/managed-settings/configuration.ts">BetaClaudeCodeManagedSettingsOrganizationMode</a></code>
- <code><a href="./src/resources/beta/organization/claude-code/managed-settings/configuration.ts">BetaClaudeCodeManagedSettingsOrganizationModeParam</a></code>
- <code><a href="./src/resources/beta/organization/claude-code/managed-settings/configuration.ts">BetaClaudeCodeManagedSettingsRBACGroupsMode</a></code>
- <code><a href="./src/resources/beta/organization/claude-code/managed-settings/configuration.ts">BetaClaudeCodeManagedSettingsRBACGroupsModeParam</a></code>

Methods:

- <code title="get /v1/organizations/claude_code/managed_settings/configuration">client.beta.organization.claudeCode.managedSettings.configuration.<a href="./src/resources/beta/organization/claude-code/managed-settings/configuration.ts">retrieve</a>({ ...params }) -> BetaClaudeCodeManagedSettingsConfiguration</code>
- <code title="post /v1/organizations/claude_code/managed_settings/configuration">client.beta.organization.claudeCode.managedSettings.configuration.<a href="./src/resources/beta/organization/claude-code/managed-settings/configuration.ts">update</a>({ ...params }) -> BetaClaudeCodeManagedSettingsConfiguration</code>

##### RBACGroups

Types:

- <code><a href="./src/resources/beta/organization/claude-code/managed-settings/rbac-groups.ts">BetaClaudeCodeRBACGroupManagedSettings</a></code>
- <code><a href="./src/resources/beta/organization/claude-code/managed-settings/rbac-groups.ts">BetaClaudeCodeRBACGroupManagedSettingsSummary</a></code>
- <code><a href="./src/resources/beta/organization/claude-code/managed-settings/rbac-groups.ts">BetaClaudeCodeRBACGroupStatus</a></code>
- <code><a href="./src/resources/beta/organization/claude-code/managed-settings/rbac-groups.ts">BetaClaudeCodeRBACGroupStatusActive</a></code>
- <code><a href="./src/resources/beta/organization/claude-code/managed-settings/rbac-groups.ts">BetaClaudeCodeRBACGroupStatusDeleted</a></code>
- <code><a href="./src/resources/beta/organization/claude-code/managed-settings/rbac-groups.ts">BetaClaudeCodeRBACGroupStatusUnknown</a></code>
- <code><a href="./src/resources/beta/organization/claude-code/managed-settings/rbac-groups.ts">BetaDeletedClaudeCodeRBACGroupManagedSettings</a></code>

Methods:

- <code title="get /v1/organizations/claude_code/managed_settings/rbac_groups/{rbac_group_id}">client.beta.organization.claudeCode.managedSettings.rbacGroups.<a href="./src/resources/beta/organization/claude-code/managed-settings/rbac-groups.ts">retrieve</a>(rbacGroupID, { ...params }) -> BetaClaudeCodeRBACGroupManagedSettings</code>
- <code title="get /v1/organizations/claude_code/managed_settings/rbac_groups">client.beta.organization.claudeCode.managedSettings.rbacGroups.<a href="./src/resources/beta/organization/claude-code/managed-settings/rbac-groups.ts">list</a>({ ...params }) -> BetaClaudeCodeRBACGroupManagedSettingsSummariesPageCursor</code>
- <code title="delete /v1/organizations/claude_code/managed_settings/rbac_groups/{rbac_group_id}">client.beta.organization.claudeCode.managedSettings.rbacGroups.<a href="./src/resources/beta/organization/claude-code/managed-settings/rbac-groups.ts">delete</a>(rbacGroupID, { ...params }) -> BetaDeletedClaudeCodeRBACGroupManagedSettings</code>
- <code title="post /v1/organizations/claude_code/managed_settings/rbac_groups/{rbac_group_id}">client.beta.organization.claudeCode.managedSettings.rbacGroups.<a href="./src/resources/beta/organization/claude-code/managed-settings/rbac-groups.ts">set</a>(rbacGroupID, { ...params }) -> BetaClaudeCodeRBACGroupManagedSettings</code>

##### RBACGroupDefault

Types:

- <code><a href="./src/resources/beta/organization/claude-code/managed-settings/rbac-group-default.ts">BetaClaudeCodeRBACGroupDefaultManagedSettings</a></code>

Methods:

- <code title="get /v1/organizations/claude_code/managed_settings/rbac_group_default">client.beta.organization.claudeCode.managedSettings.rbacGroupDefault.<a href="./src/resources/beta/organization/claude-code/managed-settings/rbac-group-default.ts">retrieve</a>({ ...params }) -> BetaClaudeCodeRBACGroupDefaultManagedSettings</code>
- <code title="post /v1/organizations/claude_code/managed_settings/rbac_group_default">client.beta.organization.claudeCode.managedSettings.rbacGroupDefault.<a href="./src/resources/beta/organization/claude-code/managed-settings/rbac-group-default.ts">update</a>({ ...params }) -> BetaClaudeCodeRBACGroupDefaultManagedSettings</code>

### ClaudeTag

Types:

- <code><a href="./src/resources/beta/organization/claude-tag/claude-tag.ts">BetaAPIKeyScopeMissingErrorDetails</a></code>
- <code><a href="./src/resources/beta/organization/claude-tag/claude-tag.ts">BetaBundleAttachmentNotSupportedErrorDetails</a></code>
- <code><a href="./src/resources/beta/organization/claude-tag/claude-tag.ts">BetaBundleLimitExceededErrorDetails</a></code>
- <code><a href="./src/resources/beta/organization/claude-tag/claude-tag.ts">BetaBundleOnCallErrorDetails</a></code>
- <code><a href="./src/resources/beta/organization/claude-tag/claude-tag.ts">BetaClaudeTagCredentialsNotEnabledErrorDetails</a></code>
- <code><a href="./src/resources/beta/organization/claude-tag/claude-tag.ts">BetaClaudeTagDefaultSettingSource</a></code>
- <code><a href="./src/resources/beta/organization/claude-tag/claude-tag.ts">BetaClaudeTagGuestPolicy</a></code>
- <code><a href="./src/resources/beta/organization/claude-tag/claude-tag.ts">BetaClaudeTagGuestPolicyAllow</a></code>
- <code><a href="./src/resources/beta/organization/claude-tag/claude-tag.ts">BetaClaudeTagGuestPolicyChannelOnly</a></code>
- <code><a href="./src/resources/beta/organization/claude-tag/claude-tag.ts">BetaClaudeTagGuestPolicyRestrict</a></code>
- <code><a href="./src/resources/beta/organization/claude-tag/claude-tag.ts">BetaClaudeTagReplyMode</a></code>
- <code><a href="./src/resources/beta/organization/claude-tag/claude-tag.ts">BetaClaudeTagReplyModeAlwaysAwake</a></code>
- <code><a href="./src/resources/beta/organization/claude-tag/claude-tag.ts">BetaClaudeTagReplyModeAutomatic</a></code>
- <code><a href="./src/resources/beta/organization/claude-tag/claude-tag.ts">BetaClaudeTagReplyModeMentionOnly</a></code>
- <code><a href="./src/resources/beta/organization/claude-tag/claude-tag.ts">BetaClaudeTagReplyModeThread</a></code>
- <code><a href="./src/resources/beta/organization/claude-tag/claude-tag.ts">BetaClaudeTagSettingSource</a></code>
- <code><a href="./src/resources/beta/organization/claude-tag/claude-tag.ts">BetaClaudeTagSettingSources</a></code>
- <code><a href="./src/resources/beta/organization/claude-tag/claude-tag.ts">BetaClaudeTagSettings</a></code>
- <code><a href="./src/resources/beta/organization/claude-tag/claude-tag.ts">BetaClaudeTagSettingsCreate</a></code>
- <code><a href="./src/resources/beta/organization/claude-tag/claude-tag.ts">BetaClaudeTagSettingsUpdate</a></code>
- <code><a href="./src/resources/beta/organization/claude-tag/claude-tag.ts">BetaClaudeTagSlackChannelIdentifiers</a></code>
- <code><a href="./src/resources/beta/organization/claude-tag/claude-tag.ts">BetaClaudeTagSlackChannelSettingSource</a></code>
- <code><a href="./src/resources/beta/organization/claude-tag/claude-tag.ts">BetaClaudeTagSlackDefaultSettingSource</a></code>
- <code><a href="./src/resources/beta/organization/claude-tag/claude-tag.ts">BetaClaudeTagSlackGridChannelSettingSource</a></code>
- <code><a href="./src/resources/beta/organization/claude-tag/claude-tag.ts">BetaClaudeTagSlackParentChannelSettingSource</a></code>
- <code><a href="./src/resources/beta/organization/claude-tag/claude-tag.ts">BetaClaudeTagSlackWorkspaceIdentifiers</a></code>
- <code><a href="./src/resources/beta/organization/claude-tag/claude-tag.ts">BetaClaudeTagSlackWorkspaceSettingSource</a></code>
- <code><a href="./src/resources/beta/organization/claude-tag/claude-tag.ts">BetaClaudeTagWritesNotEnabledErrorDetails</a></code>
- <code><a href="./src/resources/beta/organization/claude-tag/claude-tag.ts">BetaComplianceConfigurationRestrictedErrorDetails</a></code>
- <code><a href="./src/resources/beta/organization/claude-tag/claude-tag.ts">BetaDomainAlreadyExistsErrorDetails</a></code>
- <code><a href="./src/resources/beta/organization/claude-tag/claude-tag.ts">BetaDomainLimitExceededErrorDetails</a></code>
- <code><a href="./src/resources/beta/organization/claude-tag/claude-tag.ts">BetaDomainReadOnlyErrorDetails</a></code>
- <code><a href="./src/resources/beta/organization/claude-tag/claude-tag.ts">BetaOrganizationLevelScopedAPIKeyRequiredErrorDetails</a></code>
- <code><a href="./src/resources/beta/organization/claude-tag/claude-tag.ts">BetaPluginLimitExceededErrorDetails</a></code>
- <code><a href="./src/resources/beta/organization/claude-tag/claude-tag.ts">BetaPluginNotAvailableErrorDetails</a></code>
- <code><a href="./src/resources/beta/organization/claude-tag/claude-tag.ts">BetaRepositoryLimitExceededErrorDetails</a></code>
- <code><a href="./src/resources/beta/organization/claude-tag/claude-tag.ts">BetaRepositoryNotAvailableErrorDetails</a></code>
- <code><a href="./src/resources/beta/organization/claude-tag/claude-tag.ts">BetaRepositoryReadOnlyErrorDetails</a></code>
- <code><a href="./src/resources/beta/organization/claude-tag/claude-tag.ts">BetaRepositoryRenamedErrorDetails</a></code>
- <code><a href="./src/resources/beta/organization/claude-tag/claude-tag.ts">BetaRepositoryWritableErrorDetails</a></code>
- <code><a href="./src/resources/beta/organization/claude-tag/claude-tag.ts">BetaSlackChannelSetUpEnvironmentNotFoundErrorDetails</a></code>
- <code><a href="./src/resources/beta/organization/claude-tag/claude-tag.ts">BetaSlackChannelSetUpSettingsConflictErrorDetails</a></code>
- <code><a href="./src/resources/beta/organization/claude-tag/claude-tag.ts">BetaSlackChannelSetUpSettingsRefusedErrorDetails</a></code>
- <code><a href="./src/resources/beta/organization/claude-tag/claude-tag.ts">BetaBundleAttachmentNotSupportedError</a></code>
- <code><a href="./src/resources/beta/organization/claude-tag/claude-tag.ts">BetaBundleLimitExceededError</a></code>
- <code><a href="./src/resources/beta/organization/claude-tag/claude-tag.ts">BetaBundleOnCallError</a></code>
- <code><a href="./src/resources/beta/organization/claude-tag/claude-tag.ts">BetaDomainLimitExceededError</a></code>
- <code><a href="./src/resources/beta/organization/claude-tag/claude-tag.ts">BetaDomainReadOnlyError</a></code>
- <code><a href="./src/resources/beta/organization/claude-tag/claude-tag.ts">BetaPluginLimitExceededError</a></code>
- <code><a href="./src/resources/beta/organization/claude-tag/claude-tag.ts">BetaPluginNotAvailableError</a></code>
- <code><a href="./src/resources/beta/organization/claude-tag/claude-tag.ts">BetaRepositoryLimitExceededError</a></code>
- <code><a href="./src/resources/beta/organization/claude-tag/claude-tag.ts">BetaRepositoryNotAvailableError</a></code>
- <code><a href="./src/resources/beta/organization/claude-tag/claude-tag.ts">BetaRepositoryReadOnlyError</a></code>
- <code><a href="./src/resources/beta/organization/claude-tag/claude-tag.ts">BetaRepositoryRenamedError</a></code>
- <code><a href="./src/resources/beta/organization/claude-tag/claude-tag.ts">BetaRepositoryWritableError</a></code>
- <code><a href="./src/resources/beta/organization/claude-tag/claude-tag.ts">BetaSlackChannelSetUpSettingsRefusedError</a></code>
- <code><a href="./src/resources/beta/organization/claude-tag/claude-tag.ts">BetaAPIKeyScopeMissingError</a></code>
- <code><a href="./src/resources/beta/organization/claude-tag/claude-tag.ts">BetaClaudeTagCredentialsNotEnabledError</a></code>
- <code><a href="./src/resources/beta/organization/claude-tag/claude-tag.ts">BetaClaudeTagWritesNotEnabledError</a></code>
- <code><a href="./src/resources/beta/organization/claude-tag/claude-tag.ts">BetaComplianceConfigurationRestrictedError</a></code>
- <code><a href="./src/resources/beta/organization/claude-tag/claude-tag.ts">BetaOrganizationLevelScopedAPIKeyRequiredError</a></code>
- <code><a href="./src/resources/beta/organization/claude-tag/claude-tag.ts">BetaSlackChannelSetUpEnvironmentNotFoundError</a></code>
- <code><a href="./src/resources/beta/organization/claude-tag/claude-tag.ts">BetaDomainAlreadyExistsError</a></code>
- <code><a href="./src/resources/beta/organization/claude-tag/claude-tag.ts">BetaSlackChannelSetUpSettingsConflictError</a></code>

#### SlackChannels

Types:

- <code><a href="./src/resources/beta/organization/claude-tag/slack-channels.ts">BetaClaudeTagDeletedSlackChannel</a></code>
- <code><a href="./src/resources/beta/organization/claude-tag/slack-channels.ts">BetaClaudeTagSlackChannel</a></code>

Methods:

- <code title="post /v1/organizations/claude_tag/slack_channels">client.beta.organization.claudeTag.slackChannels.<a href="./src/resources/beta/organization/claude-tag/slack-channels.ts">create</a>({ ...params }) -> BetaClaudeTagSlackChannel</code>
- <code title="get /v1/organizations/claude_tag/slack_channels/{id}">client.beta.organization.claudeTag.slackChannels.<a href="./src/resources/beta/organization/claude-tag/slack-channels.ts">retrieve</a>(id, { ...params }) -> BetaClaudeTagSlackChannel</code>
- <code title="post /v1/organizations/claude_tag/slack_channels/{id}">client.beta.organization.claudeTag.slackChannels.<a href="./src/resources/beta/organization/claude-tag/slack-channels.ts">update</a>(id, { ...params }) -> BetaClaudeTagSlackChannel</code>
- <code title="get /v1/organizations/claude_tag/slack_channels">client.beta.organization.claudeTag.slackChannels.<a href="./src/resources/beta/organization/claude-tag/slack-channels.ts">list</a>({ ...params }) -> BetaClaudeTagSlackChannelsPageCursor</code>
- <code title="delete /v1/organizations/claude_tag/slack_channels/{id}">client.beta.organization.claudeTag.slackChannels.<a href="./src/resources/beta/organization/claude-tag/slack-channels.ts">delete</a>(id, { ...params }) -> BetaClaudeTagDeletedSlackChannel</code>

#### SlackWorkspaces

Types:

- <code><a href="./src/resources/beta/organization/claude-tag/slack-workspaces.ts">BetaClaudeTagSlackWorkspace</a></code>

Methods:

- <code title="get /v1/organizations/claude_tag/slack_workspaces/{id}">client.beta.organization.claudeTag.slackWorkspaces.<a href="./src/resources/beta/organization/claude-tag/slack-workspaces.ts">retrieve</a>(id, { ...params }) -> BetaClaudeTagSlackWorkspace</code>
- <code title="post /v1/organizations/claude_tag/slack_workspaces/{id}">client.beta.organization.claudeTag.slackWorkspaces.<a href="./src/resources/beta/organization/claude-tag/slack-workspaces.ts">update</a>(id, { ...params }) -> BetaClaudeTagSlackWorkspace</code>
- <code title="get /v1/organizations/claude_tag/slack_workspaces">client.beta.organization.claudeTag.slackWorkspaces.<a href="./src/resources/beta/organization/claude-tag/slack-workspaces.ts">list</a>({ ...params }) -> BetaClaudeTagSlackWorkspacesPageCursor</code>

#### Bundles

Types:

- <code><a href="./src/resources/beta/organization/claude-tag/bundles/bundles.ts">BetaClaudeTagBundle</a></code>

Methods:

- <code title="post /v1/organizations/claude_tag/bundles">client.beta.organization.claudeTag.bundles.<a href="./src/resources/beta/organization/claude-tag/bundles/bundles.ts">create</a>({ ...params }) -> BetaClaudeTagBundle</code>
- <code title="get /v1/organizations/claude_tag/bundles/{bundle_id}">client.beta.organization.claudeTag.bundles.<a href="./src/resources/beta/organization/claude-tag/bundles/bundles.ts">retrieve</a>(bundleID, { ...params }) -> BetaClaudeTagBundle</code>
- <code title="post /v1/organizations/claude_tag/bundles/{bundle_id}">client.beta.organization.claudeTag.bundles.<a href="./src/resources/beta/organization/claude-tag/bundles/bundles.ts">update</a>(bundleID, { ...params }) -> BetaClaudeTagBundle</code>
- <code title="get /v1/organizations/claude_tag/bundles">client.beta.organization.claudeTag.bundles.<a href="./src/resources/beta/organization/claude-tag/bundles/bundles.ts">list</a>({ ...params }) -> BetaClaudeTagBundlesPageCursor</code>

##### Plugins

Types:

- <code><a href="./src/resources/beta/organization/claude-tag/bundles/plugins.ts">BetaClaudeTagBundlePlugins</a></code>

Methods:

- <code title="get /v1/organizations/claude_tag/bundles/{bundle_id}/plugins">client.beta.organization.claudeTag.bundles.plugins.<a href="./src/resources/beta/organization/claude-tag/bundles/plugins.ts">retrieve</a>(bundleID, { ...params }) -> BetaClaudeTagBundlePlugins</code>
- <code title="post /v1/organizations/claude_tag/bundles/{bundle_id}/plugins">client.beta.organization.claudeTag.bundles.plugins.<a href="./src/resources/beta/organization/claude-tag/bundles/plugins.ts">update</a>(bundleID, { ...params }) -> BetaClaudeTagBundlePlugins</code>

##### Repositories

Types:

- <code><a href="./src/resources/beta/organization/claude-tag/bundles/repositories.ts">BetaClaudeTagBundleRepositories</a></code>

Methods:

- <code title="get /v1/organizations/claude_tag/bundles/{bundle_id}/repositories">client.beta.organization.claudeTag.bundles.repositories.<a href="./src/resources/beta/organization/claude-tag/bundles/repositories.ts">retrieve</a>(bundleID, { ...params }) -> BetaClaudeTagBundleRepositories</code>
- <code title="post /v1/organizations/claude_tag/bundles/{bundle_id}/repositories">client.beta.organization.claudeTag.bundles.repositories.<a href="./src/resources/beta/organization/claude-tag/bundles/repositories.ts">update</a>(bundleID, { ...params }) -> BetaClaudeTagBundleRepositories</code>

##### Credentials

Types:

- <code><a href="./src/resources/beta/organization/claude-tag/bundles/credentials.ts">BetaClaudeTagBundleCredential</a></code>
- <code><a href="./src/resources/beta/organization/claude-tag/bundles/credentials.ts">BetaClaudeTagBundleCredentialAnthropicOIDCAuth</a></code>
- <code><a href="./src/resources/beta/organization/claude-tag/bundles/credentials.ts">BetaClaudeTagBundleCredentialAuth</a></code>
- <code><a href="./src/resources/beta/organization/claude-tag/bundles/credentials.ts">BetaClaudeTagBundleCredentialAuthParam</a></code>
- <code><a href="./src/resources/beta/organization/claude-tag/bundles/credentials.ts">BetaClaudeTagBundleCredentialAuthUpdate</a></code>
- <code><a href="./src/resources/beta/organization/claude-tag/bundles/credentials.ts">BetaClaudeTagBundleCredentialAWSSigV4Auth</a></code>
- <code><a href="./src/resources/beta/organization/claude-tag/bundles/credentials.ts">BetaClaudeTagBundleCredentialBasicAuth</a></code>
- <code><a href="./src/resources/beta/organization/claude-tag/bundles/credentials.ts">BetaClaudeTagBundleCredentialBasicAuthParam</a></code>
- <code><a href="./src/resources/beta/organization/claude-tag/bundles/credentials.ts">BetaClaudeTagBundleCredentialBearerAuth</a></code>
- <code><a href="./src/resources/beta/organization/claude-tag/bundles/credentials.ts">BetaClaudeTagBundleCredentialBearerAuthParam</a></code>
- <code><a href="./src/resources/beta/organization/claude-tag/bundles/credentials.ts">BetaClaudeTagBundleCredentialBodyParamAuth</a></code>
- <code><a href="./src/resources/beta/organization/claude-tag/bundles/credentials.ts">BetaClaudeTagBundleCredentialGCPIAPAuth</a></code>
- <code><a href="./src/resources/beta/organization/claude-tag/bundles/credentials.ts">BetaClaudeTagBundleCredentialGCPServiceAccountKeyAuth</a></code>
- <code><a href="./src/resources/beta/organization/claude-tag/bundles/credentials.ts">BetaClaudeTagBundleCredentialGCPServiceAccountKeyAuthParam</a></code>
- <code><a href="./src/resources/beta/organization/claude-tag/bundles/credentials.ts">BetaClaudeTagBundleCredentialGCPServiceAccountKeyAuthUpdate</a></code>
- <code><a href="./src/resources/beta/organization/claude-tag/bundles/credentials.ts">BetaClaudeTagBundleCredentialHeader</a></code>
- <code><a href="./src/resources/beta/organization/claude-tag/bundles/credentials.ts">BetaClaudeTagBundleCredentialHeaderParam</a></code>
- <code><a href="./src/resources/beta/organization/claude-tag/bundles/credentials.ts">BetaClaudeTagBundleCredentialMCPOAuthAuth</a></code>
- <code><a href="./src/resources/beta/organization/claude-tag/bundles/credentials.ts">BetaClaudeTagBundleCredentialOAuth2AuthorizationCodeAuth</a></code>
- <code><a href="./src/resources/beta/organization/claude-tag/bundles/credentials.ts">BetaClaudeTagBundleCredentialOAuth2ClientCredentialsAuth</a></code>
- <code><a href="./src/resources/beta/organization/claude-tag/bundles/credentials.ts">BetaClaudeTagBundleCredentialOAuth2JWTBearerAuth</a></code>
- <code><a href="./src/resources/beta/organization/claude-tag/bundles/credentials.ts">BetaClaudeTagBundleCredentialOAuth2JWTBearerAuthParam</a></code>
- <code><a href="./src/resources/beta/organization/claude-tag/bundles/credentials.ts">BetaClaudeTagBundleCredentialOAuth2JWTBearerAuthUpdate</a></code>
- <code><a href="./src/resources/beta/organization/claude-tag/bundles/credentials.ts">BetaClaudeTagDeletedBundleCredential</a></code>

Methods:

- <code title="post /v1/organizations/claude_tag/bundles/{bundle_id}/credentials">client.beta.organization.claudeTag.bundles.credentials.<a href="./src/resources/beta/organization/claude-tag/bundles/credentials.ts">create</a>(bundleID, { ...params }) -> BetaClaudeTagBundleCredential</code>
- <code title="get /v1/organizations/claude_tag/bundles/{bundle_id}/credentials/{credential_id}">client.beta.organization.claudeTag.bundles.credentials.<a href="./src/resources/beta/organization/claude-tag/bundles/credentials.ts">retrieve</a>(credentialID, { ...params }) -> BetaClaudeTagBundleCredential</code>
- <code title="post /v1/organizations/claude_tag/bundles/{bundle_id}/credentials/{credential_id}">client.beta.organization.claudeTag.bundles.credentials.<a href="./src/resources/beta/organization/claude-tag/bundles/credentials.ts">update</a>(credentialID, { ...params }) -> BetaClaudeTagBundleCredential</code>
- <code title="get /v1/organizations/claude_tag/bundles/{bundle_id}/credentials">client.beta.organization.claudeTag.bundles.credentials.<a href="./src/resources/beta/organization/claude-tag/bundles/credentials.ts">list</a>(bundleID, { ...params }) -> BetaClaudeTagBundleCredentialsPageCursor</code>
- <code title="delete /v1/organizations/claude_tag/bundles/{bundle_id}/credentials/{credential_id}">client.beta.organization.claudeTag.bundles.credentials.<a href="./src/resources/beta/organization/claude-tag/bundles/credentials.ts">delete</a>(credentialID, { ...params }) -> BetaClaudeTagDeletedBundleCredential</code>

##### Domains

Types:

- <code><a href="./src/resources/beta/organization/claude-tag/bundles/domains.ts">BetaClaudeTagBundleDomain</a></code>
- <code><a href="./src/resources/beta/organization/claude-tag/bundles/domains.ts">BetaClaudeTagBundleDomainAction</a></code>
- <code><a href="./src/resources/beta/organization/claude-tag/bundles/domains.ts">BetaClaudeTagBundleDomainAllow</a></code>
- <code><a href="./src/resources/beta/organization/claude-tag/bundles/domains.ts">BetaClaudeTagBundleDomainBlock</a></code>
- <code><a href="./src/resources/beta/organization/claude-tag/bundles/domains.ts">BetaClaudeTagBundleDomainMatch</a></code>
- <code><a href="./src/resources/beta/organization/claude-tag/bundles/domains.ts">BetaClaudeTagBundleDomainMatchParam</a></code>
- <code><a href="./src/resources/beta/organization/claude-tag/bundles/domains.ts">BetaClaudeTagBundleDomainMatchUpdate</a></code>
- <code><a href="./src/resources/beta/organization/claude-tag/bundles/domains.ts">BetaClaudeTagBundleDomainMethod</a></code>
- <code><a href="./src/resources/beta/organization/claude-tag/bundles/domains.ts">BetaClaudeTagDeletedBundleDomain</a></code>

Methods:

- <code title="post /v1/organizations/claude_tag/bundles/{bundle_id}/domains">client.beta.organization.claudeTag.bundles.domains.<a href="./src/resources/beta/organization/claude-tag/bundles/domains.ts">create</a>(bundleID, { ...params }) -> BetaClaudeTagBundleDomain</code>
- <code title="get /v1/organizations/claude_tag/bundles/{bundle_id}/domains/{domain_id}">client.beta.organization.claudeTag.bundles.domains.<a href="./src/resources/beta/organization/claude-tag/bundles/domains.ts">retrieve</a>(domainID, { ...params }) -> BetaClaudeTagBundleDomain</code>
- <code title="post /v1/organizations/claude_tag/bundles/{bundle_id}/domains/{domain_id}">client.beta.organization.claudeTag.bundles.domains.<a href="./src/resources/beta/organization/claude-tag/bundles/domains.ts">update</a>(domainID, { ...params }) -> BetaClaudeTagBundleDomain</code>
- <code title="get /v1/organizations/claude_tag/bundles/{bundle_id}/domains">client.beta.organization.claudeTag.bundles.domains.<a href="./src/resources/beta/organization/claude-tag/bundles/domains.ts">list</a>(bundleID, { ...params }) -> BetaClaudeTagBundleDomainsPageCursor</code>
- <code title="delete /v1/organizations/claude_tag/bundles/{bundle_id}/domains/{domain_id}">client.beta.organization.claudeTag.bundles.domains.<a href="./src/resources/beta/organization/claude-tag/bundles/domains.ts">delete</a>(domainID, { ...params }) -> BetaClaudeTagDeletedBundleDomain</code>

##### Targets

Types:

- <code><a href="./src/resources/beta/organization/claude-tag/bundles/targets.ts">BetaClaudeTagBundleTarget</a></code>
- <code><a href="./src/resources/beta/organization/claude-tag/bundles/targets.ts">BetaClaudeTagBundleTargetCreate</a></code>
- <code><a href="./src/resources/beta/organization/claude-tag/bundles/targets.ts">BetaClaudeTagDeletedBundleTarget</a></code>
- <code><a href="./src/resources/beta/organization/claude-tag/bundles/targets.ts">BetaClaudeTagSlackChannelBundleTarget</a></code>
- <code><a href="./src/resources/beta/organization/claude-tag/bundles/targets.ts">BetaClaudeTagSlackChannelBundleTargetCreate</a></code>
- <code><a href="./src/resources/beta/organization/claude-tag/bundles/targets.ts">BetaClaudeTagSlackWorkspaceBundleTarget</a></code>
- <code><a href="./src/resources/beta/organization/claude-tag/bundles/targets.ts">BetaClaudeTagSlackWorkspaceBundleTargetCreate</a></code>

Methods:

- <code title="post /v1/organizations/claude_tag/bundles/{bundle_id}/targets">client.beta.organization.claudeTag.bundles.targets.<a href="./src/resources/beta/organization/claude-tag/bundles/targets.ts">create</a>(bundleID, { ...params }) -> BetaClaudeTagBundleTarget</code>
- <code title="get /v1/organizations/claude_tag/bundles/{bundle_id}/targets/{target_id}">client.beta.organization.claudeTag.bundles.targets.<a href="./src/resources/beta/organization/claude-tag/bundles/targets.ts">retrieve</a>(targetID, { ...params }) -> BetaClaudeTagBundleTarget</code>
- <code title="get /v1/organizations/claude_tag/bundles/{bundle_id}/targets">client.beta.organization.claudeTag.bundles.targets.<a href="./src/resources/beta/organization/claude-tag/bundles/targets.ts">list</a>(bundleID, { ...params }) -> BetaClaudeTagBundleTargetsPageCursor</code>
- <code title="delete /v1/organizations/claude_tag/bundles/{bundle_id}/targets/{target_id}">client.beta.organization.claudeTag.bundles.targets.<a href="./src/resources/beta/organization/claude-tag/bundles/targets.ts">delete</a>(targetID, { ...params }) -> BetaClaudeTagDeletedBundleTarget</code>
