# Browser toolset

`browser_toolset_20260801` is a _toolset_: one `tools[]` entry that declares a family of member tools (`navigate`, `screenshot`, `left_click`, …). Each call arrives as a `tool_use` block whose `name` is the member and whose `toolset_name` is `'browser'`.

The SDK ships no browser driver and no URL policy. It ships the abstract class a driver subclasses. Before a call reaches the driver, the SDK runs your `urlPolicy` (on `navigate`), your `filePolicy` (on `file_upload`) and then your `confirm` (on every call). An example driver for the Chrome DevTools Protocol is in [claude-quickstarts](https://github.com/anthropics/claude-quickstarts).

## Quick start

```ts
import Anthropic from '@anthropic-ai/sdk';
import { MyBrowser, examplePolicy } from './my-browser'; // your driver and your URL policy, both shown below

const browser = new MyBrowser(backend, { urlPolicy: examplePolicy(['example.com', 'iana.org']) });
try {
  const runner = new Anthropic().beta.messages.toolRunner({
    model: 'claude-sonnet-5-6',
    max_tokens: 1024,
    tools: [browser],
    messages: [{ role: 'user', content: 'Open example.com and tell me the page heading.' }],
  });
  for await (const message of runner) console.log(message);
} finally {
  await browser.close();
}
```

- You close the browser. The runner ([helpers.md](helpers.md#tool-helpers)) never does, so one instance can serve several runs.
- The runner runs a turn's browser actions in order and stops at the first one that fails or is refused. Other tools in the turn still run.
- Before you deploy a driver, read [Running a browser toolset safely](#running-a-browser-toolset-safely).

Without the runner, pass `browser.toJSON()` in the `tools` of `client.beta.messages.create()` and answer each browser `tool_use` in the reply (`message` below) with `browser.toolResult(toolUse)`. A refusal or failure comes back as an `is_error` result, and your loop must not run the turn's later browser actions:

```ts
const content = 'Not executed: an earlier action in this turn failed.';
const results: Anthropic.Beta.BetaToolResultBlockParam[] = [];
for (const use of message.content) {
  if (use.type !== 'tool_use' || use.toolset_name !== browser.toolsetName) continue;
  const { id: tool_use_id, toolset_name } = use; // a skipped tool_use still needs a result
  if (!results[results.length - 1]?.is_error) results.push(await browser.toolResult(use));
  else results.push({ type: 'tool_result', tool_use_id, toolset_name, is_error: true, content });
}
```

## Implement a driver

```ts
import {
  BetaAbstractBrowserToolset20260801,
  type BetaBrowserToolsetOptions,
  type BetaToolsetCallContext,
} from '@anthropic-ai/sdk/helpers/beta/toolsets';
import type * as Beta from '@anthropic-ai/sdk/resources/beta';

export class MyBrowser extends BetaAbstractBrowserToolset20260801 {
  protected backend: Backend; // whatever reaches your browser: a DevTools client, a hosted browser's API

  constructor(backend: Backend, options: Omit<BetaBrowserToolsetOptions, 'browserState'>) {
    const tabs = () =>
      backend.tabs().map((t) => ({ tab_id: t.id, title: t.title, url: t.url, active: t.active }));
    super({ ...options, browserState: () => ({ tabs: tabs(), state_changes: backend.drainChanges() }) });
    this.backend = backend;
  }

  protected override async navigate(ctx: BetaToolsetCallContext, input: Beta.BetaBrowserNavigateInput) {
    const page = await this.backend.goto(input.url, input.tab_id); // as the model wrote it: see Addresses
    return { url: page.url, status: page.status, title: page.title };
  }

  protected override async screenshot(ctx: BetaToolsetCallContext, input: Beta.BetaBrowserScreenshotInput) {
    return { data: await this.backend.pngBase64(input.tab_id) };
  }

  protected override async left_click(ctx: BetaToolsetCallContext, input: Beta.BetaBrowserLeftClickInput) {
    await this.backend.click(input.target, input.tab_id);
  }

  override async close() {
    await super.close(); // first: it waits for calls in flight
    await this.backend.close();
  }
}
```

Override the members your backend supports. A member you don't override is sent to the API as `enabled: false`. So is one written as an arrow-function field, which compiles but is not detected: write members as methods. From inside a member, call another member's method directly: `run` or `toolResult` there would wait on itself. `input` is what the model sent, typed as `BetaBrowser<Member>Input`, and its doc comment is the member's contract. In `file_upload`, `confirm` and your member get the `paths` and `document_ids` your file policy returned, not the model's. Import the names in this guide from `@anthropic-ai/sdk/helpers/beta/toolsets`, and the generated types from `@anthropic-ai/sdk/resources/beta`.

Members: `navigate`, `list_tabs`, `new_tab`, `switch_tab`, `close_tab`, `read_page`, `get_page_text`, `read_console`, `read_network`, `find`, `form_input`, `file_upload`, `scroll_to`, `screenshot`, `zoom`, `left_click`, `right_click`, `middle_click`, `double_click`, `triple_click`, `hover`, `left_click_drag`, `left_mouse_down`, `left_mouse_up`, `mouse_move`, `scroll`, `type` (the method is `type_`), `key`, `hold_key`, `wait`, `javascript_exec`.

- **State.** `browserState(ctx)`, the driver's report of the browser, is a required constructor option, not a method you override. The SDK calls it after every call, failed and refused ones included. Return every open tab and drain your state changes: tabs opened and downloads (the generated `BetaBrowserStateChange` types), and a `{ type: 'dialog_dismissed', kind, message }` for every native dialog you dismiss, since no member answers a dialog. Catch failures inside it: an exception from it stops the run.
- **Tabs.** Mark exactly one tab `active`, truthfully, and honor `tab_id` in every member that takes one: `confirm` is shown the tab URL from your last report, not from the browser. After `new_tab`, the new tab must be the only active one, or the call fails.
- **Results.** Each member's signature in the base class gives its return type. A string is text for the model: at most one line from an action such as a click. The SDK sends the text of a reading member such as `get_page_text` uncut, so bound its length. The model does not see what `new_tab`, `switch_tab` and `list_tabs` return: it reads the `browser_state` block.
- **Addresses.** `navigate` receives `input.url` as the model wrote it, or the word `back`, `forward` or `reload`. Read the address the way your `urlPolicy` does: add `https://` when it has no scheme, and refuse every other scheme you don't mean to open, such as `javascript:`, `view-source:`, `data:` and `file:`.
- **Coordinates.** Coordinates are viewport pixels, in the frame of a full-viewport screenshot. Capture the viewport, not the full page, at device scale factor 1, or scale the coordinates yourself. The SDK never resizes an image, and the API rejects one over [the model's image limits](https://platform.claude.com/docs/en/agents-and-tools/tool-use/computer-use-tool#handle-coordinate-scaling-for-higher-resolutions).
- **Input values.** The SDK checks only that `navigate`'s `url` is a string, and that `file_upload`'s `paths` and `document_ids` are lists of strings. Throw `ToolError` for a missing or malformed field, and for a `wait` or `hold_key` `duration` longer than you support. Nested values such as `input.target` are shared with the message history: replace them, never edit them in place. If you merge `input` into another object recursively, skip the keys `__proto__`, `constructor` and `prototype`, which reach you as the model sent them.
- **Errors.** When a member throws `ToolError` or any other exception, the model reads its text, unredacted, and the run continues. Keep paths and URLs out of it and use fixed phrases, in `download_failed.error` too: never `String(err)`. A `ToolsetUsageError`, a mistake in your code or options, propagates and stops the run.
- **Try it without the API.** Pass a hand-built `BetaToolUseBlock` to `toolResult()`, which runs the policies and `confirm` too: `await browser.toolResult({ type: 'tool_use', id: 'toolu_1', toolset_name: 'browser', name: 'navigate', input: { url: 'example.com' } })`.

## Options

To change an option, build a new toolset and a new runner. An exception from `urlPolicy`, `filePolicy` or `confirm` refuses the call.

| option        | what it is                                                                              | left unset                                                                   |
| ------------- | --------------------------------------------------------------------------------------- | ---------------------------------------------------------------------------- |
| `configs`     | `{ <member>: { enabled: boolean } }`, which turns a member on or off                    | `file_upload`, `read_console`, `read_network` and `javascript_exec` stay off |
| `urlPolicy`   | `(ctx, url) => void`, your check on the address of each `navigate`                      | `navigate` is not checked                                                    |
| `filePolicy`  | a `BetaFilePolicy`, such as `BetaNodeFilePolicy`                                        | uploads are refused, and download paths stay hidden                          |
| `confirm`     | `(ctx) => boolean`, asked before every call                                             | nothing is asked                                                             |
| `toolConfigs` | other fields of the `tools[]` entry, such as `{ cache_control: { type: 'ephemeral' } }` | none are sent                                                                |

**Approval.** Only `true` from `confirm(ctx)` approves: any other answer refuses the call (throw `ToolError` to word the refusal). Return `true` for the members you don't gate. `javascript_exec` and `file_upload` cannot be enabled without a `confirm`.

`ctx.tabURL` is the target tab's URL in the driver's last report. The page may have moved since, and the approved call runs wherever the tab is by then. `undefined` (the first call, a tab the report does not list) means the page is unknown, not that the tab is empty. If you remember approvals per site, ask again whenever the URL is missing or has no host (`about:blank`, a browser error page).

Show the approver the member, the page and the input, with every invisible character escaped (in `tabURL` too): the model may be relaying page content, and what the approver reads must be what runs.

```ts
import type { BetaConfirmContext } from '@anthropic-ai/sdk/helpers/beta/toolsets';

export async function confirm(ctx: BetaConfirmContext): Promise<boolean> {
  if (!['javascript_exec', 'file_upload'].includes(ctx.member)) return true;
  // JSON.stringify leaves non-ASCII characters as they are: escape them all; askUser is how you ask a person
  const escape = (ch: string) => `\\u{${ch.codePointAt(0)!.toString(16)}}`;
  const shown = (value: unknown) => JSON.stringify(value, null, 2).replace(/[^\n -~]/gu, escape);
  const page = ctx.tabURL ? shown(ctx.tabURL) : 'an unknown page';
  return askUser(`Allow ${ctx.member} on ${page}?\n${shown(ctx.input)}`);
}
```

**Hooks.** Override `execute(ctx, name, input)` and call `super.execute(...)` to run code around every call, or skip `super` to forward every call to a remote browser. It runs after the policies and `confirm`, so nothing checks an input you change there. Overriding `execute` marks every member as served, so the model is offered every member that is on by default: turn off the ones you don't serve in `configs`.

## Running a browser toolset safely

The pages the model visits steer its actions: a page can try to point the browser at internal services, pull files off the host or trigger consequential actions. Do all of this before you run a driver against anything but a throwaway profile.

1. **Pass a `urlPolicy`.** Left unset, `navigate` is not checked. See [URL policy](#url-policy).
2. **Intercept requests in the driver.** The policy sees only the address the model asks for: not a redirect, a subresource or a navigation a page starts. The toolset does not expose the policy, so keep it (`this.policy = options.urlPolicy`) and call it from your request handler as `await this.policy?.({}, url)`. An async policy refuses nothing unless you await it. Abort the request on any exception, and report a page-started navigation you refuse as a `{ type: 'navigation_refused' }` state change.
3. **Put egress rules on the browser's container.** Allow only the hosts the task needs. This is the backstop: interception does not see every request. An open DevTools port is unauthenticated full control of the browser and bypasses the policies and `confirm`, so let only the model loop's host reach it.
4. **Pass a `filePolicy`, or leave `file_upload` off.** `file_upload` lets the page the model is browsing read files from the browser host. See [File policy](#file-policy).
5. **Gate consequential members with `confirm`.** It sees the member, its input and the tab's URL, not what a click does. Ask a person for `javascript_exec` and `file_upload` everywhere, and for clicks, `type`, `key` and `form_input` on sites where purchases, messages or accepting terms can happen.
6. **Isolate the browser.** Run it in one container or VM per session, with a fresh profile, no credentials, no mounts beyond the upload roots and the download directory, and no filesystem shared with other tools the model can call. Keep the model loop, the toolset and the API key outside it.
7. **Treat everything a page returns as untrusted.** That includes titles, URLs, file names and downloaded files: never execute, store as trusted or forward them unchecked. URLs reach the model and `confirm` unredacted, with any credentials and `data:` bodies.

**Hosted browsers.** Egress rules and isolation (3, 6) are the provider's, so a request your interception misses can reach whatever the provider's network can. A hosted browser cannot mount your upload roots: refuse path uploads and use `document_ids`, or check paths where the browser runs.

### URL policy

`urlPolicy(ctx, url)` returns nothing to allow and throws `ToolError` to refuse. `url` is the string exactly as the model wrote it: not trimmed, not normalized, no scheme added. `back`, `forward` and `reload` are not put to the policy.

```ts
import { ToolError, type BetaURLPolicy } from '@anthropic-ai/sdk/helpers/beta/toolsets';

/** An example, not a production policy: http(s) pages on the allowed hosts or their subdomains. */
export function examplePolicy(allowedHosts: string[]): BetaURLPolicy {
  const hosts = allowedHosts.map((entry) => entry.trim().toLowerCase().replace(/\.$/, '')).filter(Boolean);
  return (_ctx, url) => {
    // A browser, or a trim() in your driver, drops these before the scheme is read: ' file:' would pass below.
    if (/[\s\x00-\x1f\x7f]/.test(url)) {
      throw new ToolError('blocked: the address contains whitespace or a control character');
    }
    // Judge what the browser will open: no scheme means https://, and URL reads a backslash as a slash.
    const withScheme = /^[a-z][a-z0-9+.-]*:/i.test(url) ? url : `https://${url}`;
    const { protocol, hostname: host } = new URL(withScheme); // a parse error throws, which also refuses
    const onAllowedHost = hosts.some((h) => host === h || host.endsWith('.' + h));
    if (!['http:', 'https:'].includes(protocol) || !onAllowedHost) {
      throw new ToolError(`blocked: ${url} is not on an allowed host`);
    }
  };
}
```

A production policy needs more: parse the address the way a browser reads it, and account for the many spellings one host or IP address has. This one reads a bare `localhost:3000` as a scheme and refuses it.

### File policy

`BetaNodeFilePolicy` is the `filePolicy` the SDK ships. It judges paths on the machine that runs the SDK, so mount the upload roots at the same path in the browser's container. To write your own, implement `BetaFilePolicy` and build on `betaCheckUploadPath(path, roots)`, exported beside `BetaNodeFilePolicy`.

```ts
import { BetaNodeFilePolicy } from '@anthropic-ai/sdk/helpers/beta/toolsets/node';

const browser = new MyBrowser(backend, {
  configs: { file_upload: { enabled: true } }, // MyBrowser must also implement file_upload
  confirm,
  filePolicy: new BetaNodeFilePolicy({
    uploadRoots: ['/task/uploads'],
    uploadDocumentIds: ['file_011CNha8iCJcU1wXNR6q4V8w'], // Files API documents the model may attach
    downloadDir: '/task/downloads',
  }),
});
```

- Create the upload roots first: a missing root grants nothing. A symlink in a root must be relative and stay inside that root. Let nothing the model can reach write to them, because the check runs once, before the driver opens the file.
- Point the driver at one dedicated download directory, outside every upload root and out of reach of the model's other tools. `downloadDir` does not move downloads: it bounds the paths the model may see, and only with `exposeDownloadPaths: true`. `BetaNodeFilePolicy` compares it with the upload roots as written, ignoring letter case, so pass real paths, not symlinks.
