# Computer toolset

`computer_toolset_20260801` is one `tools[]` entry that gives the model a family of desktop tools (`screenshot`, `left_click`, `type`, …), which the SDK's identifiers call _members_. The SDK ships no desktop driver: you subclass `BetaAbstractComputerToolset20260801` and implement the tools your backend supports.

## Quick start

```ts
import Anthropic from '@anthropic-ai/sdk';
import { MyDesktop, confirm } from './my-desktop'; // both shown below

const desktop = new MyDesktop(backend, { confirm });
try {
  const runner = new Anthropic().beta.messages.toolRunner({
    model: 'claude-sonnet-5-6',
    max_tokens: 1024,
    tools: [desktop],
    messages: [{ role: 'user', content: 'Open the calculator and compute 17 * 23.' }],
  });
  for await (const message of runner) console.log(message);
} finally {
  await desktop.close();
}
```

- You close the desktop. The runner ([helpers.md](helpers.md#tool-helpers)) never does.
- The runner runs a turn's computer actions in order and stops at the first one that fails or is refused. Other tools in the turn still run.

Without the runner, pass `desktop.toJSON()` in the `tools` of `client.beta.messages.create()` and answer each computer `tool_use` in the reply (`message` below) with `desktop.toolResult(toolUse)`. A refusal or failure comes back as an `is_error` result, and your loop must not run the turn's later computer actions:

```ts
const content = 'Not executed: an earlier computer action in this turn failed.';
const results: Anthropic.Beta.BetaToolResultBlockParam[] = [];
for (const use of message.content) {
  if (use.type !== 'tool_use' || use.toolset_name !== desktop.toolsetName) continue;
  const { id: tool_use_id, toolset_name } = use; // a skipped tool_use still needs a result
  if (!results[results.length - 1]?.is_error) results.push(await desktop.toolResult(use));
  else results.push({ type: 'tool_result', tool_use_id, toolset_name, is_error: true, content });
}
```

## Implement a driver

```ts
import {
  BetaAbstractComputerToolset20260801,
  type BetaComputerToolsetOptions,
  type BetaToolsetCallContext,
} from '@anthropic-ai/sdk/helpers/beta/toolsets';
import type { BetaComputerLeftClickInput, BetaComputerTypeInput } from '@anthropic-ai/sdk/resources/beta';

export class MyDesktop extends BetaAbstractComputerToolset20260801 {
  protected backend: Backend; // whatever reaches your desktop: a VNC client, a remote-desktop API, xdotool

  constructor(backend: Backend, options: BetaComputerToolsetOptions) {
    super(options);
    this.backend = backend;
  }

  protected override async screenshot() {
    return { data: await this.backend.pngBase64() };
  }

  protected override async left_click(ctx: BetaToolsetCallContext, input: BetaComputerLeftClickInput) {
    await this.backend.click(input.coordinate, input.text); // see Coordinates
  }

  protected override async type_(ctx: BetaToolsetCallContext, input: BetaComputerTypeInput) {
    await this.backend.type(input.text);
  }

  override async close() {
    await super.close(); // first: it waits for calls in flight
    await this.backend.close();
  }
}
```

Override the tools your backend supports: `key`, `hold_key`, `type` (the method is `type_`), `cursor_position`, `mouse_move`, `left_mouse_down`, `left_mouse_up`, `left_click`, `left_click_drag`, `right_click`, `middle_click`, `double_click`, `triple_click`, `scroll`, `wait`, `screenshot`, `zoom`. `input` is what the model sent, typed as `BetaComputer<Tool>Input` from `@anthropic-ai/sdk/resources/beta`, and its doc comment is the tool's contract. A tool you don't override is sent to the API as `enabled: false`. So is one written as an arrow-function field, which compiles but is not detected: write tools as methods. From inside a tool, call another tool's method directly: `run` or `toolResult` there would wait on itself.

- **Results.** `screenshot` and `zoom` return a `BetaScreenshotResult`, and `cursor_position` a `BetaComputerCursorPositionResult`. Every other tool returns nothing, or one line of text for the model. The SDK never resizes an image, and the API rejects one over [the model's image limits](https://platform.claude.com/docs/en/agents-and-tools/tool-use/computer-use-tool#handle-coordinate-scaling-for-higher-resolutions). Capture a `zoom` region at display resolution, not from the scaled screenshot.
- **Coordinates.** Every coordinate the model sends is in pixels of the full screenshot, not of the display or a `zoom` image. Your driver scales them to display pixels, reports `cursor_position` back in screenshot pixels, and keeps the capture size fixed for the session. Scale into a new array: the arrays in `input` are shared with the message history.
- **Input values.** The SDK does not check `input`. Throw `ToolError` for a missing or malformed field, a coordinate outside the display (don't clamp it), and a `duration`, `repeat` or `scroll_amount` your backend should not honor.
- **Errors.** When a tool throws `ToolError` (from `@anthropic-ai/sdk/helpers/beta/toolsets`) or any other exception, the model reads its text, unredacted, and the run continues. Keep error text to fixed phrases: an exception's message can carry screen content, a host name or a session token. A `ToolsetUsageError`, a mistake in your code or options, propagates and stops the run.
- **Try it without the API.** Pass a hand-built `BetaToolUseBlock` to `toolResult()`: `await desktop.toolResult({ type: 'tool_use', id: 'toolu_1', toolset_name: 'computer', name: 'left_click', input: { coordinate: [640, 360] } })`.

## Options

- `configs: { zoom: { enabled: false } }` turns a tool off.
- `toolConfigs: { cache_control: { type: 'ephemeral' } }` sets `cache_control` on the `tools[]` entry.
- `confirm` is asked before each call runs, and only `true` approves: any other answer refuses the call, and so does an exception (throw `ToolError` to word the refusal). Without one, nothing is asked, clicks included. The constructor requires one while `type`, `key` or `hold_key` is enabled. Turning them off doesn't stop key presses, because the `text` of a click, scroll or drag still reaches your driver. Show the approver the tool and its input, with every invisible character escaped: the model may be relaying screen content, and what the approver reads must be what runs.

```ts
import type { BetaComputerConfirmContext } from '@anthropic-ai/sdk/helpers/beta/toolsets';

export async function confirm(ctx: BetaComputerConfirmContext): Promise<boolean> {
  // the `text` of a click, scroll or drag can press any key
  const pressesKeys = 'text' in ctx.input && !!ctx.input.text;
  if (!['type', 'key', 'hold_key'].includes(ctx.member) && !pressesKeys) return true;
  // JSON.stringify leaves non-ASCII characters as they are: escape them all
  const escape = (ch: string) => `\\u{${ch.codePointAt(0)!.toString(16)}}`;
  return askUser(`Allow ${ctx.member}?\n${JSON.stringify(ctx.input, null, 2).replace(/[^\n -~]/gu, escape)}`);
}
```

**Hooks.** Override `execute(ctx, name, input)` and call `super.execute(...)` to run code around every call, or skip `super` to forward every call to a remote desktop. It runs after `confirm`, so nothing checks an input you change there. Overriding `execute` marks every tool as served, so the model is offered all of them: turn off the ones you don't serve in `configs`.

## Running a computer toolset safely

What is on the screen steers the model: a page, a document or a message can try to make it type into the wrong window or trigger consequential actions. Before you run a driver against anything but a throwaway machine:

1. **Isolate the desktop.** Run it in one container or VM per session, with no credentials or host mounts and egress only to the hosts the task needs. Keep the model loop, the toolset and the API key outside it.
2. **Gate consequential actions with `confirm`.** It sees the tool and its input, not what a click does on the screen. If the desktop has applications that can send, pay or delete, have a person approve clicks too. With a terminal, a run dialog or a launcher focused, whatever is typed runs as a command. The `text` of a click, scroll or drag can press any key, so ask about those calls too.
3. **Treat the screen as untrusted.** Never execute, store as trusted or forward screen contents, window titles or clipboard text unchecked.
