# Message Helpers

## Streaming Responses

```ts
anthropic.messages.stream({ … }, options?): MessageStream
```

`anthropic.messages.stream()` returns a `MessageStream`, which emits events, has an async
iterator, and exposes helper methods to accumulate stream events into a convenient shape and make it easy to reason
about the conversation.

Alternatively, you can use `anthropic.messages.create({ stream: true, … })` which returns an async
iterable of the chunks in the stream and uses less memory (most notably, it does not accumulate a message
object for you).

If you need to cancel a stream, you can `break` from a `for await` loop or call `stream.abort()`.

If the stream fails, a `for await` loop yields the events that arrived before the failure and then throws the
error.

See an example of streaming helpers in action in [`examples/streaming.ts`](examples/streaming.ts).

## MessageStream API

### Events

#### `.on('connect', () => …)`

The first event that is fired when the connection with the Anthropic API is established.

#### `.on('streamEvent', (event: MessageStreamEvent, snapshot: Message) => …)`

The event fired when a stream event is received from the API. Not fired when it is not streaming. The snapshot
returns an accumulated `Message` which is progressively built-up over events.

An event of a type this SDK version doesn't know is passed through as received, with the snapshot unchanged.
It isn't fired for anything that arrives before `message_start`, because there is no snapshot yet. `for await` and
`.toReadableStream()` do yield those events.

#### `.on('text', (textDelta: string, textSnapshot: string) => …)`

The event fired when a text delta is sent by the API. The second parameter returns a `textSnapshot`.

#### `.on('inputJson', (partialJson: string, jsonSnapshot: unknown) => …)`

The event fired when a json delta is sent by the API. The second parameter returns a `jsonSnapshot`.

#### `.on('message', (message: Message) => …)`

The event fired when a message is done being streamed by the API. Corresponds to the `message_stop` SSE event.

#### `.on('contentBlock', (content: ContentBlock) => …)`

The event fired when a content block is done being streamed by the API. Corresponds to the
`content_block_stop` SSE event.

#### `.on('incompleteContentBlock', (content: BetaIncompleteContentBlock) => …)`

Beta streams only. With `resumption` enabled and the `resumption-2026-10-08` beta, a block that was cut off fires this
event in place of `contentBlock`, and moves from the message's `content` to its `incomplete_content`. `finalText()` leaves
its text out, and rejects if there is no other text. The response that resumes the turn repeats the block. `text`,
`thinking`, `inputJson` and `citation` do not fire for the repeated output, but their snapshots include it.

#### `.on('finalMessage', (message: Message) => …)`

The event fired for the final message. Currently this is equivalent to the `message` event, but is fired after
it.

#### `.on('error', (error: AnthropicError) => …)`

The event fired when an error is encountered while streaming.

#### `.on('abort', (error: APIUserAbortError) => …)`

The event fired when the stream receives a signal to abort.

#### `.on('end', () => …)`

The last event fired in the stream.

### Methods

#### `.abort()`

Aborts the runner and the streaming request, equivalent to `.controller.abort()`. Calling `.abort()` on a
`MessageStream` will also abort any in-flight network requests.

#### `await .done()`

An empty promise which resolves when the stream is done.

#### `.currentMessage`

Returns the current state of the message that is being accumulated, or `undefined` if there is no such
message.

#### `await .finalMessage()`

A promise which resolves with the last message received from the API. Throws if no such message exists.

#### `await .finalText()`

A promise which resolves with the text of the last message received from the API.

### Fields

#### `.messages`

A mutable array of all messages in the conversation.

#### `.controller`

The underlying `AbortController` for the runner.

## Structured Outputs

The SDK provides helpers for parsing structured JSON outputs from Claude using JSON Schema, Zod, or any library implementing [Standard Schema](https://standardschema.dev).

### Usage with Zod

```ts
import { zodOutputFormat } from '@anthropic-ai/sdk/helpers/zod';
import Anthropic from '@anthropic-ai/sdk';
import { z } from 'zod/v4';

const client = new Anthropic();

const NumbersResponse = z.object({
  primes: z.array(z.number()),
});

const message = await client.messages.parse({
  model: 'claude-sonnet-5-6',
  max_tokens: 1024,
  messages: [{ role: 'user', content: 'What are the first 3 prime numbers?' }],
  output_config: {
    format: zodOutputFormat(NumbersResponse),
  },
});

console.log(message.parsed_output?.primes); // [2, 3, 5]
```

### Usage with Standard Schema (Valibot, ArkType, ...)

Standard Schema support is currently available under the beta namespace (`@anthropic-ai/sdk/helpers/beta/standard-schema` with `client.beta.messages.parse()`).

```ts
import { betaStandardSchemaOutputFormat } from '@anthropic-ai/sdk/helpers/beta/standard-schema';
import Anthropic from '@anthropic-ai/sdk';
import * as v from 'valibot';
import { toStandardJsonSchema } from '@valibot/to-json-schema';

const client = new Anthropic();

const NumbersResponse = toStandardJsonSchema(
  v.object({
    primes: v.array(v.number()),
  }),
);

const message = await client.beta.messages.parse({
  model: 'claude-sonnet-5-6',
  max_tokens: 1024,
  messages: [{ role: 'user', content: 'What are the first 3 prime numbers?' }],
  output_config: {
    format: betaStandardSchemaOutputFormat(NumbersResponse),
  },
});

console.log(message.parsed_output?.primes); // [2, 3, 5]
```

The JSON schema sent to the API is derived from the schema's `~standard.jsonSchema` (Standard JSON Schema) interface. For libraries or versions that don't implement it, pass the `jsonSchema` option explicitly.

### Usage with JSON Schema

```ts
import { jsonSchemaOutputFormat } from '@anthropic-ai/sdk/helpers/json-schema';
import Anthropic from '@anthropic-ai/sdk';

const client = new Anthropic();

const NumbersResponse = {
  type: 'object',
  properties: {
    primes: { type: 'array', items: { type: 'number' } },
  },
  required: ['primes'],
} as const;

const message = await client.messages.parse({
  model: 'claude-sonnet-5-6',
  max_tokens: 1024,
  messages: [{ role: 'user', content: 'What are the first 3 prime numbers?' }],
  output_config: {
    format: jsonSchemaOutputFormat(NumbersResponse),
  },
});

console.log(message.parsed_output?.primes); // [2, 3, 5]
```

### `zodOutputFormat(zodObject)`

Creates a JSON schema output format from a Zod schema. The response will be validated and parsed using Zod.

### `betaStandardSchemaOutputFormat(schema, options?)`

Creates a JSON schema output format from a [Standard Schema](https://standardschema.dev). The response will be validated and parsed using the schema's (synchronous) `~standard.validate`. Options:

- `jsonSchema?: Record<string, unknown>` - The JSON schema to send to the API, instead of deriving it from `~standard.jsonSchema`

### `jsonSchemaOutputFormat(schema, options?)`

Creates a JSON schema output format from a raw JSON schema. Options:

- `transform?: boolean` - Whether to transform the schema for Claude compatibility (default: `true`)

### Examples

See the following example files:

- [`examples/structured-outputs-zod.ts`](examples/structured-outputs-zod.ts)
- [`examples/structured-outputs-standard-schema.ts`](examples/structured-outputs-standard-schema.ts)
- [`examples/structured-outputs-json-schema.ts`](examples/structured-outputs-json-schema.ts)
- [`examples/structured-outputs-streaming.ts`](examples/structured-outputs-streaming.ts)
- [`examples/structured-outputs-raw.ts`](examples/structured-outputs-raw.ts)

## Message Threads

A message thread (beta) keeps the conversation on the server, so each request sends only the new messages instead of the whole history. `client.beta.messages.thread(...)` takes what `create()` takes and sends nothing until the first turn.

```ts
const thread = client.beta.messages.thread({
  model: 'claude-sonnet-5-6',
  max_tokens: 1024,
  system: 'You are a support agent for Acme.',
});

const first = await thread.send({ role: 'user', content: "My order #4821 hasn't arrived." });
const second = await thread.send({ role: 'user', content: "It's been two weeks." });
```

`thread.toolRunner()` runs the [tool loop](#tool-helpers) over this thread.

With `resumption` enabled and the `resumption-2026-10-08` beta, a `send()` with no messages resumes a reply that has a token. If `thread.toolRunner()` stopped there, call it again instead.

The params and `headers` of the call that stopped, credentials included, carry over to that resume unless you pass new ones, `update()` them or change them with a tool runner's `setMessagesParams()`. To go back to the thread's own value, or after editing a value in place, use `update()`, because `setMessagesParams()` doesn't count those as changes. The API rejects a resume that changes most params. New `headers` replace all of the call's. Its `fallback_credit_token` and its other request options, such as `signal`, don't carry over.

Objects you pass aren't copied and edits to them can reach later requests, including automatic resumes, so give each user their own thread and objects.

If you use `thread.toolRunner()` or might resume by hand, set credentials and MCP servers on the thread, not per call. A runner that resumes a call sends the tool results without that call's values. Pass per-call values again after any failed call or broken stream, or when you pass a token or disable resumption.

A tool runner that resumes a turn also runs the turn's earlier tool calls, which are not in the message it yields, even after a `break` (unless they were in the `deferredToolCalls` of an earlier runner on the same thread, as they are with `runToolsEagerly`). To choose which calls run, finish the turn with `send()` instead, then answer its calls in `thread.messages` yourself.

If `send()` or `stream()` fails and `thread.messages` is longer than before the call, the thread kept your message. Call `send()` with no messages to try again, because sending the message again would repeat it. Otherwise, make the same call again.

After an automatic resume fails or you leave its stream, trying again starts the call over, so output is billed again and tools can run again. The thread keeps that call's container, and its `system` and `tools` if it created the thread. Pass its other params and options again. If the call started that container, use `thread.update()` before you try again to set `container` to `null`, or to just `{ skills: [...] }` if it has skills. If you gave the thread a resumption token and it didn't keep your message, pass the token again. Otherwise the token stays in `thread.params`, so remove it if you reuse them with other messages.

See [`examples/message-threads.ts`](examples/message-threads.ts).

## Resuming a turn automatically

`betaAutoResumeMiddleware` finishes turns that stop early, so that one call returns the whole turn. When a response stops at `max_tokens`, the server timeout or `pause_turn`, the middleware resumes the turn, and you get all the output as one response.

```ts
import Anthropic, { betaAutoResumeMiddleware } from '@anthropic-ai/sdk';

const client = new Anthropic({ middleware: [betaAutoResumeMiddleware({ maxResumes: 3 })] });
```

- Pass `maxResumes`, `shouldResume` or both. At a limit, you get the turn as it is.
- `max_tokens` and `timeout` apply to each request, not to the whole turn. `usage` is the total of the turn. If more than one model served the turn, `usage` covers only the last one, and `usage.iterations` covers them all.
- To change the limits for one call, pass another instance in the `middleware` request option. The last one wins.
- If a request that resumes the turn fails, the call throws its error.
- If a turn cannot be resumed, for example because `max_tokens` is too small, a block that was cut off is in `incomplete_content`, not `content`.
- If the answer is still cut off when resuming stops, `parse()` and a stream's `finalMessage()` give a `parsed_output` of `null`, unless a complete text block came before it.
- To turn it off for one call, pass `resumption: { type: 'disabled' }`.
- A [thread](#message-threads) resumes its turns within the same limits. A tool runner stops at a turn that reaches them.
- Add it to `middleware` directly. If you wrap it in another middleware, threads do not resume and tool runners ignore its limits.
- It does not apply to requests that set `thread`, to `countTokens()` or to batches, and they do not get the `resumption-2026-10-08` beta. If they need it, pass it in `betas`.
- It cannot be combined with `betaRefusalFallbackMiddleware`. To handle refusals, use the `fallbacks` request param, where it is available. Fallbacks are not tried once a turn resumes. With auto-resume on, a fallback model starts the text again instead of continuing it, so text before a `fallback` block can be repeated after it. To avoid showing it twice, clear the reply's displayed text since the last tool result when that block arrives, and send the history back unchanged. The `text` event does not include the block, so listen for `contentBlock` too.

See [`examples/auto-resume.ts`](examples/auto-resume.ts).

## Tool Helpers

The SDK provides helper functions to create runnable tools that can be automatically invoked by the `.toolRunner()` method. These helpers simplify tool creation with JSON Schema, Zod, or [Standard Schema](https://standardschema.dev) validation.

### Usage

```ts
import { betaZodTool } from '@anthropic-ai/sdk/helpers/beta/zod';
import { z } from 'zod/v4';

const weatherTool = betaZodTool({
  name: 'get_weather',
  inputSchema: z.object({
    location: z.string(),
  }),
  description: 'Get the current weather in a given location',
  run: (input) => {
    return `The weather in ${input.location} is foggy and 60°F`;
  },
});

const finalMessage = await anthropic.beta.messages.toolRunner({
  model: 'claude-sonnet-5-6',
  max_tokens: 1000,
  messages: [{ role: 'user', content: 'What is the weather in San Francisco?' }],
  tools: [weatherTool],
});

console.log(finalMessage.content);
```

#### Advanced usage

When you need to process intermediate messages or control the conversation flow, you can iterate through
`BetaToolRunner`.

```ts
const runner = anthropic.beta.messages.toolRunner({
  model: 'claude-sonnet-5-6',
  max_tokens: 1000,
  messages: [{ role: 'user', content: 'What is the weather in San Francisco?' }],
  tools: [weatherTool],
});

// Process each message as it arrives
for await (const message of runner) {
  console.log(message);
}

// Get the final result
console.log(await runner);
```

See [`examples/tools-helpers-advanced.ts`](examples/tools-helpers-advanced.ts) for a more in-depth
example.

#### Streaming

```ts
const runner = anthropic.beta.messages.toolRunner({
  model: 'claude-sonnet-5-6',
  max_tokens: 1000,
  messages: [{ role: 'user', content: 'What is the weather in San Francisco?' }],
  tools: [calculatorTool],
  stream: true,
});

// When streaming, the runner returns BetaMessageStream
for await (const messageStream of runner) {
  for await (const event of messageStream) {
    console.log('event:', event);
  }
  console.log('message:', await messageStream.finalMessage());
}

console.log(await runner);
```

See [`examples/tools-helpers-advanced-streaming.ts`](examples/tools-helpers-advanced-streaming.ts) for a more
in-depth example.

##### Running tools while the reply streams

By default, the runner runs a reply's tools after your loop body for that reply ends. With `runToolsEagerly: true` and `stream: true`, each tool starts as soon as the model finishes writing its call. A toolset's call starts early too when the toolset's earlier calls have ended, and otherwise waits for the reply. Its `confirm` is still asked before each call runs. To hold a call until your loop body ends, pass it to `runner.deferToolCall()` when you see it. It won't have started yet. `runner.deferredToolCalls` lists the held calls without waiting, so read it after the stream ends.

```ts
const runner = anthropic.beta.messages.toolRunner({
  model: 'claude-sonnet-5-6',
  max_tokens: 1000,
  messages: [{ role: 'user', content: 'Clean up the log files in /tmp/demo.' }],
  tools: [listFiles, deleteFile],
  stream: true,
  runToolsEagerly: true,
});

for await (const messageStream of runner) {
  for await (const event of messageStream) {
    if (
      event.type === 'content_block_start' &&
      event.content_block.type === 'tool_use' &&
      event.content_block.name === 'delete_file'
    ) {
      runner.deferToolCall(event.content_block);
    }
  }

  const held = runner.deferredToolCalls;
  if (held.length > 0 && !(await confirm(held))) break;
}
```

Here, `break` means the held call never runs. A tool that has started runs to the end, even if the reply is cut short or you replace the history. The model then never gets its result and may ask for the same call again. So defer calls that aren't safe to run twice. See [`examples/tools-helpers-deferred-streaming.ts`](examples/tools-helpers-deferred-streaming.ts).

#### Cancellation

The `BetaToolRunner` supports cancellation via `AbortSignal`. The signal is passed to both API calls and tool `run` methods via the `BetaToolRunContext`.

```ts
const controller = new AbortController();

const runner = anthropic.beta.messages.toolRunner(
  {
    model: 'claude-sonnet-5-6',
    max_tokens: 1000,
    messages: [{ role: 'user', content: 'Do a long task' }],
    tools: [
      betaZodTool({
        name: 'long_task',
        inputSchema: z.object({ query: z.string() }),
        description: 'A long-running task',
        run: async (input, context) => {
          // Throws AbortError if already cancelled before run() was called
          context?.signal?.throwIfAborted();
          // Pass the signal to downstream operations for mid-flight cancellation
          const result = await fetch(url, { signal: context?.signal });
          return result.text();
        },
      }),
    ],
  },
  { signal: controller.signal },
);

// Cancel after 5 seconds
setTimeout(() => controller.abort(), 5000);

const finalMessage = await runner;
```

You can also set or update the signal after creating the runner:

```ts
runner.setRequestOptions({ signal: controller.signal });
```

#### Compaction

With the `compact-2026-09-04` beta you decide when a conversation is compacted: a request with the `compaction` param returns a single `compaction` block, which then replaces the messages it summarizes. In a tool runner, call `runner.compactBeforeNextTurn()` and the runner does this for you.

```ts
const runner = anthropic.beta.messages.toolRunner({
  model: 'claude-sonnet-5-6',
  max_tokens: 1000,
  betas: ['compact-2026-09-04'],
  messages: [{ role: 'user', content: 'Find every page that mentions rate limits.' }],
  tools: [searchDocsTool],
});

for await (const message of runner) {
  if (message.usage.input_tokens > 100_000) {
    runner.compactBeforeNextTurn();
  }
}
```

The call only schedules the compaction. Once the current turn has finished, including any tool calls, the runner requests a summary, replaces its message history with the compaction response the API returns, and carries on. A turn that was paused (`pause_turn`) is resumed and finished first. If the current turn is the last one, the runner compacts and then stops. If you call it before iterating, the compaction is the first request, unless a paused turn has to be finished first.

The compaction response is yielded like any other message and doesn't count towards `max_iterations`. It has `stop_reason: 'compaction'`, the summary is in the `content` of its first content block, and its top-level `usage.input_tokens` and `usage.output_tokens` are 0: what the compaction cost is in `usage.iterations`. Calling `compactBeforeNextTurn()` while handling that message does nothing, so a threshold like the one above doesn't compact twice.

`compactBeforeNextTurn()` takes the same config as the `compaction` param of `messages.create()`, for example to give your own summarization instructions:

```ts
runner.compactBeforeNextTurn({ type: 'summarize', instructions: 'Keep the page URLs found so far.' });
```

A few things to know:

- Calling it again before the compaction runs replaces the pending one.
- The runner doesn't add the beta for you, so pass `betas: ['compact-2026-09-04']`.
- A compaction request returns only the compaction block, never a reply, so the API doesn't accept `compaction` together with `context_management` or with the params that only shape a reply: `stop_sequences`, a `tool_choice` that forces a tool (`any` or `tool`), and `output_config.format` (or the deprecated `output_format`), including the `output_config.format` of any entry in `fallbacks`. The runner leaves these out of the compaction request and sends them again afterwards. `compactBeforeNextTurn()` throws if `context_management` has a `compact_*` edit, and so does adding one with `setMessagesParams()` while a compaction is scheduled.
- While you're handling the compaction response, `pushMessages()` and replacing `messages` with `setMessagesParams()` throw, because the compaction response is about to replace the messages. Other params can still be changed.
- If the API returns no summary, the runner logs a warning and keeps the history as it is.
- If the run ends on a turn that was cut short (`stop_reason: 'max_tokens'`, for example), the pending compaction is skipped with a warning if the turn has tool calls that never ran or can still be resumed. With the resumption beta, the same goes for a turn whose last complete block is thinking or a server tool's call or result. It is also skipped if `max_iterations` ends the run after a turn with tool calls, or you `break` out of the loop.
- When the runner compacts on the last turn and a summary comes back, the compaction response is the last message it receives, so that is what `await runner` and `runner.done()` resolve to.
- The `compaction` param itself can't be set on a tool runner, because every request in the loop would compact again.

### `betaZodTool`

Zod schemas can be used to define the input schema for your tools:

```ts
import { betaZodTool } from '@anthropic-ai/sdk/helpers/beta/zod';

const weatherTool = betaZodTool({
  name: 'get_weather',
  inputSchema: z.object({
    location: z.string().describe('The city and state, e.g. San Francisco, CA'),
    unit: z.enum(['celsius', 'fahrenheit']).default('fahrenheit'),
  }),
  description: 'Get the current weather in a given location',
  run: async (input) => {
    return `The weather in ${input.location} is ${input.unit === 'celsius' ? '22°C' : '72°F'}`;
  },
});
```

### `betaStandardSchemaTool`

Any schema library implementing [Standard Schema](https://standardschema.dev) (Valibot, ArkType, Zod, Effect Schema, ...) can be used to define the input schema for your tools:

```ts
import { betaStandardSchemaTool } from '@anthropic-ai/sdk/helpers/beta/standard-schema';
import * as v from 'valibot';
import { toStandardJsonSchema } from '@valibot/to-json-schema';

const weatherTool = betaStandardSchemaTool({
  name: 'get_weather',
  inputSchema: toStandardJsonSchema(
    v.object({
      location: v.pipe(v.string(), v.description('The city and state, e.g. San Francisco, CA')),
      unit: v.optional(v.picklist(['celsius', 'fahrenheit']), 'fahrenheit'),
    }),
  ),
  description: 'Get the current weather in a given location',
  run: async (input) => {
    return `The weather in ${input.location} is ${input.unit === 'celsius' ? '22°C' : '72°F'}`;
  },
});
```

As with `betaStandardSchemaOutputFormat`, pass the `jsonSchema` option if the schema doesn't implement `~standard.jsonSchema`.

### `betaTool`

You can use JSON Schema to define the input schema for your tools. `betaTool` will infer the type of `input` for you
based on the supplied JSON Schema.

```ts
import { betaTool } from '@anthropic-ai/sdk/helpers/beta/json-schema';

const calculatorTool = betaTool({
  name: 'calculator',
  inputSchema: {
    type: 'object',
    properties: {
      operation: { type: 'string', enum: ['add', 'subtract', 'multiply', 'divide'] },
      a: { type: 'number' },
      b: { type: 'number' },
    },
    required: ['operation', 'a', 'b'],
  },
  description: 'Perform basic arithmetic operations',
  run: (input) => {
    const { operation, a, b } = input;
    switch (operation) {
      case 'add':
        return String(a + b);
      case 'subtract':
        return String(a - b);
      case 'multiply':
        return String(a * b);
      case 'divide':
        return String(a / b);
      default:
        throw new Error(`Unknown operation: ${operation}`);
    }
  },
});
```

### Other tool definition fields

`betaZodTool`, `betaStandardSchemaTool` and `betaTool` also accept every other field of the tool definition, named as in the API, and send it as given:

```ts
const weatherTool = betaZodTool({
  name: 'get_weather',
  inputSchema: z.object({ location: z.string() }),
  description: 'Get the current weather in a given location',
  strict: true,
  cache_control: { type: 'ephemeral' },
  run: async (input) => `The weather in ${input.location} is 72°F`,
});
```

`mcpTool`, `mcpTools` and `betaMemoryTool` take the other fields of their tool definition as their last argument.

### `client.messages.toolRunner(params): BetaToolRunner`

**Parameters:** All standard message parameters except `compaction` (see [Compaction](#compaction)), plus:

- `tools: Array<BetaToolUnion | BetaRunnableTool>` - Array of tools
- `max_iterations?: number` - Maximum number of tool execution iterations (default: no limit)
- `thread?: false` - The tool runner keeps its conversation in a [message thread](#message-threads) by default; `false` sends the whole history with every request

**Returns:**: `BetaToolRunner`

### `BetaToolRunner` API

#### `BetaToolRunner.done()`

Waits for the conversation to complete and returns the final message.

The promise rejects if the run fails, which includes leaving the loop over a stream that has failed. The runner can
then be iterated again, and a later `done()` call returns the promise for that next run.

```ts
// Start consuming the iterator
for await (const message of runner) {
  console.log('Message:', message);
}

// Wait for completion
const finalMessage = await runner.done();
```

#### `BetaToolRunner.runUntilDone()`

Waits for the conversation and returns the final assistant message. Unlike `done()`, this will eagerly read the stream.

```ts
const finalMessage = await runner.runUntilDone();
```

#### Direct await

The BetaToolRunner is directly awaitable, which is equivalent to calling `.runUntilDone()`:

```ts
const finalMessage = await runner;
```

#### `BetaToolRunner.setMessagesParams()`

Updates the conversation parameters. Can accept new parameters or a mutator function. `system` and `tools` cannot change during a run unless the runner was created with `thread: false`.

```ts
// Direct parameter update
runner.setMessagesParams({
  ...runner.params,
  model: 'claude-haiku-5-5',
  max_tokens: 500,
});

// Using mutator function
runner.setMessagesParams((prevParams) => ({
  ...prevParams,
  max_tokens: prevParams.max_tokens * 2,
  messages: [...prevParams.messages, { role: 'user', content: 'Additional context' }],
}));
```

#### `BetaToolRunner.pushMessages()`

Adds messages to the conversation history.

```ts
runner.pushMessages(
  { role: 'user', content: 'Please also consider this information...' },
  { role: 'assistant', content: 'I understand, let me factor that in.' },
);
```

#### `BetaToolRunner.compactBeforeNextTurn()`

Schedules a compaction of the conversation for when the current turn has finished. Takes the same config as the `compaction` param of `messages.create()` and defaults to `{ type: 'summarize' }`. See [Compaction](#compaction).

```ts
runner.compactBeforeNextTurn();
```

#### `BetaToolRunner.addTools()` and `BetaToolRunner.removeTools()`

Changing `tools` in the middle of a conversation misses the prompt cache for everything sent so far. With the `inline-tools-2026-09-15` beta a tool change is sent as a message instead, and these two methods do that for you. `tools` is sent exactly as you first passed it on every request.

```ts
const runner = anthropic.beta.messages.toolRunner({
  model: 'claude-sonnet-5-6',
  max_tokens: 1000,
  betas: ['inline-tools-2026-09-15'],
  messages: [{ role: 'user', content: 'How many orders shipped late last week?' }],
  tools: [readFileTool],
});

for await (const message of runner) {
  if (database.justConnected()) {
    runner.addTools(queryDatabaseTool);
  }
  if (database.justDisconnected()) {
    runner.removeTools(queryDatabaseTool); // or by name: 'query_database'
  }
}
```

`addTools()` takes runnable tools and raw tool definitions, as `tools` does, but not a runnable toolset or a raw definition of a toolset the runner has. The whole definition is sent to the model either way.

- A runnable tool can be called from the request that carries its definition. If a runnable tool of the same name is already there, the new one replaces it straight away: a call the model has already made in the message you're handling runs the new one.
- A raw definition is sent as given and is never run by the tool runner, which also stops running a tool of the same name. That is what you want for server tools, such as `{ type: 'web_search_20250305', name: 'web_search' }`, which the API runs. A call to a raw client tool gets the same "not found" error result as when it is passed in `tools`.
- An `mcp_toolset` definition also needs its server in `mcp_servers`, which `addTools()` doesn't change.

`removeTools()` takes the tools themselves or their names.

- The tool stops being run straight away. If the model has already called it in the message you're handling, that call gets the same "not found" error result as a call to an unknown tool, and the tool isn't run. Calls that have already started still finish.
- The tool stays removed whatever happens to the message history later. To bring it back, pass it to `addTools()` again.
- Removing a server tool only tells the model.

A few things to know:

- Changes made while you're handling a message are sent together as one `role: "system"` message, in the order you made them, right after that turn's tool results. Changes made before iterating follow the initial messages.
- After a paused turn (`pause_turn`) the turn is sent back as it came, and the changes go out with the request after that.
- Changes still waiting when the run ends are never sent.
- In the rare case where a compaction response comes back without `tool_changes` even though the messages it summarized added or removed tools, the model goes back to the tools in `tools`, and the runner doesn't detect it. Call `addTools()` / `removeTools()` again after that compaction if you need the change restored.
- The runner doesn't add the beta for you, so pass `betas: ['inline-tools-2026-09-15']`.
- Changing `tools` with `setMessagesParams()` misses the prompt cache, does not undo what these methods did, and works only with `thread: false`.
- Use either these methods or `tool_addition` / `tool_removal` blocks you append yourself for a given tool, not both.
- Runnable toolsets, such as a browser or computer toolset, can't be added or removed this way: build a new runner, or change them with `setMessagesParams()` on a run with `thread: false`.

#### `BetaToolRunner.setRequestOptions()`

Updates the request options (e.g., headers, abort signal) for future API calls and tool executions.

```ts
// Direct options update
const controller = new AbortController();
runner.setRequestOptions({ signal: controller.signal });

// Using mutator function to preserve existing options
runner.setRequestOptions((prev) => ({
  ...prev,
  signal: controller.signal,
}));
```

#### `BetaToolRunner.generateToolResponse(signal?)`

Gets the tool response for the last assistant message (if any tools need to be executed). Accepts an optional `AbortSignal` parameter that will be passed to tool `run` methods; defaults to the signal from request options.

```ts
for await (const message of runner) {
  const toolResponse = await runner.generateToolResponse();
  if (toolResponse) {
    console.log('Tool results:', toolResponse.content);
  }
}
```

#### `BetaToolRunner.params`

Read-only access to the current conversation parameters.

```ts
console.log('Current model:', runner.params.model);
console.log('Message count:', runner.params.messages.length);
```

### `ToolError`

When a tool encounters an error, you can throw a `ToolError` to return structured content blocks as the error result instead of just a string message. The ToolRunner will catch this error and send the content back to the model with `is_error: true`. From a browser or computer toolset, only a `ToolError`'s text blocks are sent.

```ts
import { ToolError } from '@anthropic-ai/sdk/resources/beta/messages';

const screenshotTool = betaZodTool({
  name: 'take_screenshot',
  inputSchema: z.object({ url: z.string() }),
  description: 'Take a screenshot of a webpage',
  run: async (input) => {
    try {
      const screenshot = await takeScreenshot(input.url);
      return [{ type: 'image', source: { type: 'base64', data: screenshot, media_type: 'image/png' } }];
    } catch (e) {
      // Return structured error content with an image showing what went wrong
      throw new ToolError([
        { type: 'text', text: `Failed to screenshot ${input.url}: ${e.message}` },
        { type: 'image', source: { type: 'base64', data: errorScreenshot, media_type: 'image/png' } },
      ]);
    }
  },
});
```

You can also throw a `ToolError` with a simple string:

```ts
throw new ToolError('Invalid input: URL must start with https://');
```

### Examples

See the following example files for more usage patterns:

- [`examples/tools-helpers-zod.ts`](examples/tools-helpers-zod.ts) - Zod-based tools
- [`examples/tools-helpers-standard-schema.ts`](examples/tools-helpers-standard-schema.ts) - Standard Schema (Valibot) tools
- [`examples/tools-helpers-json-schema.ts`](examples/tools-helpers-json-schema.ts) - JSON Schema tools
- [`examples/tools.ts`](examples/tools.ts) - Basic tool usage

## Browser toolset

The browser toolset has its own guide, [browser-toolset.md](browser-toolset.md): subclassing `BetaAbstractBrowserToolset20260801` to drive a real browser, its options, policies and result types, and how to run one safely.

## Computer toolset

The computer toolset has its own guide, [computer-toolset.md](computer-toolset.md): subclassing `BetaAbstractComputerToolset20260801` to drive a desktop, its options and result types, the coordinate and image rules, and how to run one safely.

# Self-Hosted Environment Runner

The SDK exposes a few building blocks for serving managed-agents sessions from a self-hosted environment:

- `client.beta.environments.work.worker({ ... })` — the full worker (an `EnvironmentWorker`, also exported from `@anthropic-ai/sdk/helpers/beta/environments`): polls the environment for work and, for each session, sets up the workdir and skills, runs your tools, and keeps the work item alive until the session is done. `worker.handleItem(...)` does the same for one item you've already claimed.
- `client.beta.environments.work.poller(...)` — polling only (a `WorkPoller`): claims work items and yields each one, and stops the item when your loop body returns.
- `client.beta.sessions.events.toolRunner(...)` — the sessions-side counterpart to `client.beta.messages.toolRunner` (a `SessionToolRunner`): runs the matching tool for each call the session is waiting on, posts the result, and yields a `DispatchedToolCall`. Use it directly to observe each call. It sends no heartbeats for the work item; the worker does.

The tool implementations themselves live in a separate Node-only module — `@anthropic-ai/sdk/tools/agent-toolset/node` — alongside `@anthropic-ai/sdk/tools/memory/node`. `betaAgentToolset20260401(ctx)` returns the standard `agent_toolset_20260401` set (`bash`, `read`, `write`, `edit`, `glob`, `grep`) as `BetaRunnableTool` objects, the same shape `client.beta.messages.toolRunner` accepts. The individual factories — `betaBashTool`, `betaReadTool`, `betaWriteTool`, `betaEditTool`, `betaGlobTool`, `betaGrepTool` — are exported too.

```ts
import Anthropic from '@anthropic-ai/sdk';
import { betaAgentToolset20260401 } from '@anthropic-ai/sdk/tools/agent-toolset/node';

const client = new Anthropic();

// `tools` is a factory, called with the context of each session.
await client.beta.environments.work
  .worker({
    environmentId: process.env.ANTHROPIC_ENVIRONMENT_ID!,
    environmentKey: process.env.ANTHROPIC_ENVIRONMENT_KEY!,
    workdir: '/workspace',
    tools: (ctx) => [...betaAgentToolset20260401(ctx), myCustomTool],
  })
  .run(AbortSignal.timeout(60 * 60_000));
```

If you already hold a claimed work item — e.g. an `ant beta:worker poll --on-work` script handed one to a fresh process — call `handleItem`. With no arguments it reads `ANTHROPIC_WORK_ID`, `ANTHROPIC_ENVIRONMENT_ID`, `ANTHROPIC_SESSION_ID` and `ANTHROPIC_ENVIRONMENT_KEY`, so inside that command it is just:

```ts
await client.beta.environments.work.worker({ workdir: '/workspace', tools }).handleItem();
```

Pass the values explicitly when you have the objects in hand (e.g. you iterate the poller yourself, with `autoStop: false` because `handleItem` stops the item):

```ts
await client.beta.environments.work.worker({ workdir: '/workspace', tools }).handleItem({
  workId: work.id,
  environmentId: work.environment_id,
  sessionId: work.data.id,
  environmentKey: process.env.ANTHROPIC_ENVIRONMENT_KEY!,
  workSecret: work.secret ?? undefined,
});
```

`betaAgentToolset20260401(ctx)` returns a plain array — filter or extend it to customise:

```ts
const tools = betaAgentToolset20260401(ctx).filter((t) => t.name !== 'grep'); // remove
const tools = [...betaAgentToolset20260401(ctx), myCustomTool]; // extend with any BetaRunnableTool
```

> **Calls run one at a time by default.** Pass a higher `maxConcurrentCalls` (`null` for no limit) to run the calls of different session threads concurrently. Your tools must then be safe to call concurrently.

> **Keep custom tools non-blocking.** A `run` that blocks the event loop (a CPU-bound loop, `fs.readFileSync`, `execSync`) can cost the worker its work item, so await async APIs or move CPU-heavy work to a worker thread or child process. An interrupt or the 325 s limit can cancel a call, so honor `context?.signal`, from the second argument of `run`.

If you want the pieces separately — e.g. to observe each tool call, or to manage the work lifecycle yourself — drive the poller and the session tool runner directly:

```ts
import {
  betaAgentToolset20260401,
  setupSkills,
  type AgentToolContext,
} from '@anthropic-ai/sdk/tools/agent-toolset/node';

const environmentKey = process.env.ANTHROPIC_ENVIRONMENT_KEY!;
// The per-session calls authenticate with the environment key too.
const sessionClient = client.withOptions({ authToken: environmentKey });

for await (const work of client.beta.environments.work.poller({
  environmentId: process.env.ANTHROPIC_ENVIRONMENT_ID!,
  environmentKey,
})) {
  if (work.data.type !== 'session') continue;
  const ctx: AgentToolContext = { workdir: '/workspace', client, sessionId: work.data.id };
  // Downloads the session's skills into `{workdir}/skills/<name>/`.
  const cleanupSkills = await setupSkills(ctx);
  try {
    for await (const call of sessionClient.beta.sessions.events.toolRunner(work.data.id, {
      tools: betaAgentToolset20260401(ctx),
    })) {
      console.log(`${call.name} -> ${call.isError ? 'error' : 'ok'}`);
    }
  } finally {
    await cleanupSkills();
  }
}
```

The toolset executes shell and file operations directly on the host. Run it inside a container or other isolation boundary you control.

See [`examples/managed-agents-self-hosted-sandbox-worker.ts`](examples/managed-agents-self-hosted-sandbox-worker.ts) for a complete example.
